# Anthropic Sandbox Runtime (srt)

A lightweight sandboxing tool for enforcing filesystem and network restrictions on arbitrary processes at the OS level, without requiring a container.

`srt` uses native OS sandboxing primitives (`sandbox-exec` on macOS, `bubblewrap` on Linux) and proxy-based network filtering. It can be used to sandbox the behaviour of agents, local MCP servers, bash commands and arbitrary processes.

> **Beta Research Preview**
>
> The Sandbox Runtime is a research preview developed for [Claude Code](https://www.claude.com/product/claude-code) to enable safer AI agents. It's being made available as an early open source preview to help the broader ecosystem build more secure agentic systems. As this is an early research preview, APIs and configuration formats may evolve. We welcome feedback and contributions to make AI agents safer by default!

## Installation

```bash
npm install -g @anthropic-ai/sandbox-runtime
```

## Basic Usage

```bash
# Network restrictions
$ srt "curl anthropic.com"
Running: curl anthropic.com
<html>...</html>  # Request succeeds

$ srt "curl example.com"
Running: curl example.com
Connection blocked by network allowlist  # Request blocked

# Filesystem restrictions
$ srt "cat README.md"
Running: cat README.md
# Anthropic Sandb...  # Current directory access allowed

$ srt "cat ~/.ssh/id_rsa"
Running: cat ~/.ssh/id_rsa
cat: /Users/ollie/.ssh/id_rsa: Operation not permitted  # Specific file blocked
```

## Overview

This package provides a standalone sandbox implementation that can be used as both a CLI tool and a library. It's designed with a **secure-by-default** philosophy tailored for common developer use cases: processes start with minimal access, and you explicitly poke only the holes you need.

**Key capabilities:**

- **Network restrictions**: Control which hosts/domains can be accessed via HTTP/HTTPS and other protocols
- **Filesystem restrictions**: Control which files/directories can be read/written
- **Unix socket restrictions**: Control access to local IPC sockets
- **Violation monitoring**: On macOS, tap into the system's sandbox violation log store for real-time alerts

### Example Use Case: Sandboxing MCP Servers

A key use case is sandboxing Model Context Protocol (MCP) servers to restrict their capabilities. For example, to sandbox the filesystem MCP server:

**Without sandboxing** (`.mcp.json`):

```json
{
  "mcpServers": {
    "filesystem": {
      "command": "npx",
      "args": ["-y", "@modelcontextprotocol/server-filesystem"]
    }
  }
}
```

**With sandboxing** (`.mcp.json`):

```json
{
  "mcpServers": {
    "filesystem": {
      "command": "srt",
      "args": ["npx", "-y", "@modelcontextprotocol/server-filesystem"]
    }
  }
}
```

Then configure restrictions in `~/.srt-settings.json`:

```json
{
  "filesystem": {
    "denyRead": [],
    "allowWrite": ["."],
    "denyWrite": ["~/sensitive-folder"]
  },
  "network": {
    "allowedDomains": [],
    "deniedDomains": []
  }
}
```

Now the MCP server will be blocked from writing to the denied path:

```
> Write a file to ~/sensitive-folder
✗ Error: EPERM: operation not permitted, open '/Users/ollie/sensitive-folder/test.txt'
```

## How It Works

The sandbox uses OS-level primitives to enforce restrictions that apply to the entire process tree:

- **macOS**: Uses `sandbox-exec` with dynamically generated [Seatbelt profiles](https://reverse.put.as/wp-content/uploads/2011/09/Apple-Sandbox-Guide-v1.0.pdf)
- **Linux**: Uses [bubblewrap](https://github.com/containers/bubblewrap) for containerization with network namespace isolation
- **Windows**: Runs the sandboxed process under a dedicated `srt-sandbox` local user account, with a [Windows Filtering Platform](https://learn.microsoft.com/en-us/windows/win32/fwp/windows-filtering-platform-start-page) egress fence keyed on that account's SID, a write-restricted token, and explicit ACEs on the working tree

![0d1c612947c798aef48e6ab4beb7e8544da9d41a-4096x2305](https://github.com/user-attachments/assets/76c838a9-19ef-4d0b-90bb-cbe1917b3551)

### Dual Isolation Model

Both filesystem and network isolation are required for effective sandboxing. Without file isolation, a compromised process could exfiltrate SSH keys or other sensitive files. Without network isolation, a process could escape the sandbox and gain unrestricted network access.

**Filesystem Isolation** enforces read and write restrictions:

- **Read** (deny-then-allow pattern): By default, read access is allowed everywhere. You can deny broad regions (e.g., `/Users`) and then re-allow specific paths within them (e.g., `.`). `allowRead` takes precedence over `denyRead` — the opposite of write, where `denyWrite` takes precedence over `allowWrite`. A `denyRead` entry that is more specific than the `allowRead` region it falls inside (e.g. `denyRead: ["**/.env"]` or `["./secrets"]` with `allowRead: ["."]`) still stays denied.
- **Write** (allow-only pattern): By default, write access is denied everywhere. You must explicitly allow paths (e.g., `.`, `/tmp`). An empty allow list means no write access.

**Network Isolation** (allow-only pattern): By default, all network access is denied. You must explicitly allow domains. An empty allowedDomains list means no network access. Network traffic is routed through proxy servers running on the host:

- **Linux**: Requests are routed via the filesystem over a Unix domain socket. The network namespace of the sandboxed process is removed entirely, so all network traffic must go through the proxies running on the host (listening on Unix sockets that are bind-mounted into the sandbox)

- **macOS**: The Seatbelt profile allows communication only to a specific localhost port. The proxies listen on this port, creating a controlled channel for all network access

- **Windows**: A machine-wide WFP filter set blocks outbound connections made by processes running as the `srt-sandbox` account except loopback to the proxy port range. The proxies listen inside that range, creating a controlled channel for all network access. The filters do not follow a sandboxed process that puts a different token on a thread before creating a socket, nor traffic that a system service carries on its behalf; see the Windows [Known limitations](#known-limitations)

Both HTTP/HTTPS (via HTTP proxy) and other TCP traffic (via SOCKS5 proxy) are mediated by these proxies, which enforce your domain allowlists and denylists.

For more details on sandboxing in Claude Code, see:

- [Claude Code Sandboxing Documentation](https://docs.claude.com/en/docs/claude-code/sandboxing)
- [Beyond Permission Prompts: Making Claude Code More Secure and Autonomous](https://www.anthropic.com/engineering/claude-code-sandboxing)

## Architecture

```
src/
├── index.ts                  # Library exports
├── cli.ts                    # CLI entrypoint (srt command)
├── utils/                    # Shared utilities
│   ├── debug.ts             # Debug logging
│   ├── settings.ts          # Settings reader (permissions + sandbox config)
│   ├── platform.ts          # Platform detection
│   └── exec.ts              # Command execution utilities
└── sandbox/                  # Sandbox implementation
    ├── sandbox-manager.ts    # Main sandbox manager
    ├── sandbox-schemas.ts    # Zod schemas for validation
    ├── sandbox-violation-store.ts # Violation tracking
    ├── sandbox-utils.ts      # Shared sandbox utilities
    ├── http-proxy.ts         # HTTP/HTTPS proxy for network filtering
    ├── socks-proxy.ts        # SOCKS5 proxy for network filtering
    ├── linux-sandbox-utils.ts # Linux bubblewrap sandboxing
    ├── macos-sandbox-utils.ts # macOS sandbox-exec sandboxing
    └── windows-sandbox-utils.ts # Windows srt-win sandboxing
```

## Usage

### As a CLI tool

The `srt` command (Anthropic Sandbox Runtime) wraps any command with security boundaries:

```bash
# Run a command in the sandbox
srt echo "hello world"

# With debug logging
srt --debug curl https://example.com

# Specify custom settings file
srt --settings /path/to/srt-settings.json npm install
```

The settings file is optional — with no file at `~/.srt-settings.json`, `srt`
runs with built-in defaults: no network access, no writes outside the default
write paths, and unrestricted reads. A settings file that _is_ there but is
empty, cannot be read, or does not validate is an error: `srt` says so and
exits rather than falling back to those defaults, which are a different
config rather than a weaker one — falling back would drop the file's
`denyRead`, `allowRead` and credential rules along with everything else it
said. The same goes for a file named with `--settings`, which must also
exist.

#### Updating the config while the command runs: `--control-fd`

`--control-fd <fd>` reads config updates from a descriptor the caller has
already opened, one JSON object per line in the same shape as the settings
file. Each line replaces the whole config and is validated against the same
schema, so a line is a complete config rather than a patch: `network` and
`filesystem` are required, and a key the line leaves out goes back to its
default.

```bash
# fd 3 is the read end of a pipe the caller writes lines to
srt --control-fd 3 -- npm test
```

What an accepted line changes once the command is running:

- The network lists — `network.allowedDomains`, `deniedDomains` (with
  `deniedDomainReasons`) and `deniedResolvedAddresses` — take effect on the
  next connection, on every platform: the proxy consults them per request,
  and the resolved-address check is rebuilt from the same line. So do
  `network.mitmProxy` and `network.tlsTerminate.excludeDomains`, which it
  reads per request too.
- `credentials.sigv4` takes effect on the next request, provided srt
  started with a `credentials` block: the signing hook is installed only
  then, and reads the policies per request rather than capturing them.
- Nothing else changes. The filesystem rules are already in the seatbelt
  profile, the bubblewrap argv or the Windows ACEs, the credential masks
  were built when the command was wrapped, and the running proxy servers
  captured `network.parentProxy`, and whether TLS is terminated at all,
  when they started.
- On Windows, srt notices a line whose file-access set (`filesystem.*`
  together with `credentials.files`) differs from the one applied at
  startup, and says so only under `SRT_DEBUG`: the ACL grant is
  session-wide, so the set applied at startup stays in force. The rest of
  the line is applied as above.

How srt reads the channel, and what it refuses:

- The descriptor must be an integer **3 or above** and readable — `0`-`2`
  are the standard streams. srt exits with an error instead of running the
  command when it cannot read the descriptor it was given, so a dead
  channel never passes for a live one. A channel that dies before it has
  delivered a single update takes the command down with it; one that dies
  after says so and leaves the command running under the config last
  applied.
- A line that is not a valid config is reported on stderr and dropped; the
  previous config stays in force. The line itself goes to the debug log
  rather than to the terminal, and a blank line is ignored silently.
- srt starts reading only once the sandbox is up, so an update written
  before then waits in the channel rather than being lost — and cannot be
  overwritten by the config the sandbox starts with. Such a line may be read
  while the command is still being wrapped, and is then the config it is
  wrapped with, filesystem rules included. Whether it is read that early
  depends on how long the wrap takes (on Linux, a deny glob over a large
  tree is long enough), so a rule the command must start under belongs in
  the settings file.
- srt **exits with the wrapped command** and does not wait for the writer
  to close the descriptor. End of input is not an error either: the
  command keeps running under the config last applied.
- Give srt a **dedicated, read-only end**. srt puts a pipe or socket into
  non-blocking mode, and that flag lives on the open file description, so
  anything else holding the same description — a shell's `exec 3<fifo`, a
  `pass_fds` of a descriptor the parent goes on using — gets `EAGAIN` from
  its own blocking reads from then on.
- On macOS and Linux the sandboxed command does not get the descriptor: srt
  points that slot at `/dev/null` for the command, so nothing inside the
  sandbox can read the updates or write a config of its own. On Windows the
  command is spawned with the three standard streams alone, so the control
  descriptor is not among the descriptors it is handed.

### As a standalone proxy with an external decider: `srt proxy`

`srt proxy` (or the single-file `srt-proxy` executable built by `bun run build:srt-proxy`) runs only SRT's HTTP proxy, with no sandboxed child, for a host that runs the workload elsewhere. It accepts on a listening socket the host hands in, terminates every CONNECT in-process, and forwards a request only when a separate decider process, reached over another inherited descriptor, allows it. See [docs/srt-proxy.md](docs/srt-proxy.md) for the command line, the decider protocol and the security model.

### As a library

```typescript
import {
  SandboxManager,
  type SandboxRuntimeConfig,
} from '@anthropic-ai/sandbox-runtime'
import { spawn } from 'child_process'

// Define your sandbox configuration
const config: SandboxRuntimeConfig = {
  network: {
    allowedDomains: ['example.com', 'api.github.com'],
    deniedDomains: [],
  },
  filesystem: {
    denyRead: ['~/.ssh'],
    allowWrite: ['.', '/tmp'],
    denyWrite: ['.env'],
  },
}

// Initialize the sandbox (starts proxy servers, etc.)
await SandboxManager.initialize(config)

// Wrap a command with sandbox restrictions
const sandboxedCommand = await SandboxManager.wrapWithSandbox(
  'curl https://example.com',
)

// Execute the sandboxed command
const child = spawn(sandboxedCommand, { shell: true, stdio: 'inherit' })

// Handle exit and cleanup after child process completes
child.on('exit', async code => {
  console.log(`Command exited with code ${code}`)
  // Cleanup when done (optional, happens automatically on process exit)
  await SandboxManager.reset()
})
```

**Violation attribution (`commandId` / `commandText`).** Violations observed while a wrapped command runs (seatbelt log lines, seccomp events, proxy denies) are stored under an attribution key, and `annotateStderrWithSandboxFailures(key, stderr)` / `getViolationsForCommand(key)` look them up by that same key. By default the key is the wrapped string itself. Pass an opaque per-invocation `commandId` (e.g. a tool-use id) to key by that instead — recommended: keys compare on their first 100 characters, so long commands sharing a prefix would otherwise cross-attribute, and a rerun of the same text would inherit the earlier run's events. If the string you _execute_ is not the command the invocation _represents_ (e.g. you wrap an assembled `source <snapshot> && eval '<cmd>'`), also pass `commandText: '<cmd>'`: it is what `ignoreViolations` command patterns match against and what each violation reports as its `command`. A `commandId` you pass to `wrapWithSandbox` must be the same non-empty string you then pass to `annotateStderrWithSandboxFailures` / `getViolationsForCommand`; an empty one is treated as no `commandId` at all, so the key is the command.

Only the key is cut to 100 characters. As of v0.0.76 the reported `command` — and the text `ignoreViolations` command patterns are matched against — is the whole command for an invocation wrapped without a `commandId`, not its first 100 characters; a pattern can therefore only suppress more than it did before, never less. An attribution key no invocation of this process registered (the carriers are writable from inside the sandbox) is reported sanitized and cut to that same key length.

```typescript
const wrapped = await SandboxManager.wrapWithSandbox(
  assembledCommand, // what actually runs
  undefined,
  undefined,
  undefined,
  { commandId: invocationId, commandText: rawCommand },
)
// ... run it ...
const annotated = SandboxManager.annotateStderrWithSandboxFailures(
  invocationId,
  stderr,
)
```

**Asking about a host no rule decides (the ask callback).** The second argument to `SandboxManager.initialize` is an optional `SandboxAskCallback`. It is asked about a destination that neither `network.deniedDomains`, nor `network.allowedDomains`, nor a per-command allow list (next section) decided, and it is never asked under `network.strictAllowlist`. Without a callback such a destination is denied. The callback resolves to one of:

- `true` - allow the connection. Only the value `true` allows.
- `false` - deny it. The violation line reports the generic reason `user denied`.
- `{ allow: false, reason: '...' }` - deny it, and report `reason` in the violation line in place of the generic text, so that whoever reads the `<sandbox_violations>` block (a model included) learns why and what to do instead. The sandboxed client reads it too, as the status phrase of the `403` that answers its CONNECT.

Any other answer denies, whether it is truthy or not, and reports the generic reason. That includes an object that carries a `reason` without saying `allow: false`, such as `{ allow: true, reason: '...' }`: its reason is not reported.

The reason is sanitized before it is stored, the way the rest of a violation line is. Each run of control characters (line breaks and tabs included) or of invisible ones (zero-width characters, the joiner among them, and bidi controls) becomes one space; `<` and `>` are removed, so `re-run with <host> listed` is stored as `re-run with host listed`; the ends are trimmed. The result is cut to 500 characters, counted as UTF-16 code units the way `String.prototype.length` counts them. A reason with nothing left after that falls back to `user denied`. Write it as one line of plain text.

**Behaviour change in the first release after 0.0.79:** the filter used to allow on any truthy answer, so a callback that resolved to a truthy value other than `true` (`1`, a string, any object) allowed the connection. It now denies. For the same reason, `{ allow: false, reason }` returned to an older release would be read there as an allow, because an object is truthy. `SandboxManager.askCallbackDenyReason` is `true` on a release that understands the object: check it before returning one, and deny with a plain `false` where it is absent.

```typescript
const deny = (reason: string) =>
  SandboxManager.askCallbackDenyReason
    ? { allow: false as const, reason }
    : false

await SandboxManager.initialize(config, async ({ host, port }) => {
  if (await userApproves(host, port)) return true
  return deny(`${host} was not approved for this session`)
})
```

**Per-command network allow lists (`registerCommandNetworkLists`).** One invocation can carry an allow list of its own, in addition to the configured one, for as long as it runs:

```typescript
import { randomBytes } from 'node:crypto'

// 128 bits of randomness, 22 characters. See below for why nothing less will do.
const commandId = randomBytes(16).toString('base64url')
const wrapped = await SandboxManager.wrapWithSandbox(
  command,
  undefined,
  undefined,
  undefined,
  { commandId },
)

SandboxManager.registerCommandNetworkLists(commandId, {
  allowedDomains: ['registry.example.org', '*.cdn.example.org:443'],
})
const child = spawn(wrapped, { shell: true })
const unregister = () => SandboxManager.unregisterCommandNetworkLists(commandId)
child.once('exit', unregister)
child.once('error', unregister) // the child never started
```

Entries use the grammar and the matcher of `network.allowedDomains` and get the same validation. `registerCommandNetworkLists` throws on an invalid entry, and on a `commandId` shorter than 22 characters (an unpaired surrogate does not count). Registering an id again replaces its list; `unregisterCommandNetworkLists` is a no-op for an id that has none; `reset()` removes every registration.

The order of evaluation for a connection is:

1. a `network.deniedDomains` match denies;
2. a `network.allowedDomains` match allows;
3. `network.strictAllowlist` denies;
4. a match in the list registered for the id the connection presents allows;
5. the ask callback decides if there is one, and otherwise the connection is denied.

So a per-command entry never overrides a configured `deniedDomains` entry, and is ignored entirely under `strictAllowlist`. It never enters `network.*` either: `getConfig()` and `getNetworkRestrictionConfig()` do not show it, and the default `injectHosts` scope of a masked credential, which is `network.allowedDomains`, does not grow. A host allowed this way still goes through the resolved-address check when it is dialed, and an IP literal in a per-command list adds no exemption there.

What the id has to be, and what this feature is not: the proxy learns which invocation a connection belongs to from the proxy username, and the username is presented by the client inside the sandbox. The id is therefore the **only** thing binding a connection to an allow list. It **must** be unguessable: at least 128 bits of randomness, never a counter, a timestamp or anything derived from the command. A sandboxed process that presents another live invocation's id gets that invocation's allows, so this is attribution, not a boundary between concurrent commands of one session. Register just before spawning the wrapped command, and unregister when the child exits or never started: a registration that outlives its command widens the window in which its id is worth presenting. As with every attribution key, only the first 100 characters of an id take part. Keep ids ASCII: a list under a non-ASCII id whose encoded form does not fit in the proxy username (255 bytes) registers and never applies.

No list applies while `network.httpProxyPort` names an external proxy: the wrap gives that proxy no username, so no connection carries an id. `registerCommandNetworkLists` still succeeds (and says so in one line under `SRT_DEBUG`), and every connection is decided as if no list existed.

#### Available exports

```typescript
// Main sandbox manager
export { SandboxManager } from '@anthropic-ai/sandbox-runtime'

// Violation tracking
export { SandboxViolationStore } from '@anthropic-ai/sandbox-runtime'

// TypeScript types
export type {
  SandboxRuntimeConfig,
  NetworkConfig,
  FilesystemConfig,
  IgnoreViolationsConfig,
  SandboxAskCallback,
  FsReadRestrictionConfig,
  FsWriteRestrictionConfig,
  NetworkRestrictionConfig,
} from '@anthropic-ai/sandbox-runtime'
```

## Configuration

### Settings File Location

By default, the sandbox runtime looks for configuration at `~/.srt-settings.json`. You can specify a custom path using the `--settings` flag:

```bash
srt --settings /path/to/srt-settings.json <command>
```

### Complete Configuration Example

```json
{
  "network": {
    "allowedDomains": [
      "github.com",
      "*.github.com",
      "lfs.github.com",
      "api.github.com",
      "npmjs.org",
      "*.npmjs.org"
    ],
    "deniedDomains": ["malicious.com"],
    "allowUnixSockets": ["/var/run/docker.sock"],
    "allowLocalBinding": false
  },
  "filesystem": {
    "denyRead": ["~/.ssh"],
    "allowRead": [],
    "allowWrite": [".", "src/", "test/", "/tmp"],
    "denyWrite": [".env", "config/production.json"]
  },
  "ignoreViolations": {
    "*": ["/usr/bin", "/System"],
    "git push": ["/usr/bin/nc"],
    "npm": ["/private/tmp"]
  },
  "enableWeakerNestedSandbox": false,
  "allowNestedUserNamespaces": false,
  "enableWeakerNetworkIsolation": false,
  "allowAppleEvents": false
}
```

### Configuration Options

#### Network Configuration

Uses an **allow-only pattern** - all network access is denied by default.

- `network.allowedDomains` - Array of allowed domains (supports wildcards like `*.example.com`). Empty array = no network access. An optional `:port` suffix (`api.example.com:443`, `*.example.com:8443`) restricts an entry to that destination port; entries without a port match any port.
  - IPv6 literals must be bracketed, RFC 3986-style: `[::1]`, `[2001:db8::1]:443`. An unbracketed multi-colon entry is rejected as ambiguous (`2001:db8::1:443` is itself a valid address).
- `network.deniedDomains` - Array of denied domains (checked first, takes precedence over allowedDomains). Same `:port` suffix, and a bare `*` (or `*:22`) is accepted for deny-all.
- `network.deniedDomainReasons` - Optional map from a `deniedDomains` entry (matched by exact string) to a model-facing reason that appears in the `<sandbox_violations>` line when that entry denies a connection — say what is blocked and the sanctioned alternative (e.g. `{"github.com:22": "SSH pushes to GitHub are blocked; use an https:// remote"}`). Entries without a reason report a generic one. For SSH destinations (port 22), the reason is also delivered in-band: an SSH client tunneled through a no-auth SOCKS ProxyCommand (e.g. BSD `nc -X 5`) receives a pre-key-exchange SSH disconnect whose description is the reason, which OpenSSH prints verbatim — keep such reasons under ~400 ASCII characters, imperative first, since OpenSSH truncates and escapes non-ASCII. A client that does authenticate, as the `GIT_SSH_COMMAND` srt injects does, gets the reason on any port as the status phrase of the `403` that answers its CONNECT, which is what that command, and many an HTTP client, prints. There it is cleaned and cut as in the violation line, and every non-ASCII character becomes `?`, since clients disagree on how to read one in a status line.
- `network.allowRead`, `allowWrite`, `askRead`, `askWrite`, `denyRead`, `denyWrite` - Rules on requests, see below.
- `network.allowLocalBinding` - Let sandboxed commands use local ports directly (boolean, default: false). macOS: bind and accept on any local port, and connect to `localhost` on any port. Windows: connect to loopback addresses on any TCP or UDP port; it is part of the machine-wide install, see [Local servers on Windows](#local-servers-on-windows). Linux: ignored — the sandbox has its own network namespace, whose loopback is always usable and is not the host's.
- `network.allowLocalPorts` - macOS only: ports on `localhost` that sandboxed commands may connect to directly (e.g. `[5432]`). Grants no binding or accepting. What listens there runs outside the sandbox, so a local proxy on such a port carries traffic past the allowlist.

**Resolved-address check.** The allow/deny lists match by _name_, but whoever controls a permitted name's DNS (or any label under a permitted wildcard) controls what it resolves to. So before dialing an allowed **hostname** directly, the proxy resolves it once, drops any address in a denied set, and connects to a surviving address (the address that passed the check is the one dialed — there is no second lookup). If nothing survives, the connection is refused like any other policy denial: HTTP/CONNECT get `403` (`X-Proxy-Error: blocked-by-sandbox-runtime`, the reason in the body and, for a CONNECT, as the status phrase), SOCKS gets "connection not allowed by ruleset", and a `deny network-outbound host:port (resolved to a loopback address)` line — naming the class of address (loopback, link-local, this host's, cloud metadata, deny-listed, listed, …), not the address itself, which only the debug log carries — is recorded in the violation store.

The denied set is: loopback (`127.0.0.0/8`, `::1`), unspecified (`0.0.0.0/8`, `::`), link-local (`169.254.0.0/16`, `fe80::/10`), multicast (`224.0.0.0/4`, `ff00::/8`), broadcast, the cloud instance-metadata / platform endpoints that live outside link-local (`100.100.100.200`, `168.63.129.16`, `192.0.0.192`, `fd00:ec2::/32`, `fd20:ce::254`, `fd00:c1::a9fe:a9fe`, `fd00:42::42`), every address currently assigned to one of this host's own network interfaces (a service bound to `0.0.0.0` answers on the LAN or global address exactly as it does on loopback), every IP literal listed in `deniedDomains` (honouring its `:port` if it has one), and anything in `deniedResolvedAddresses`. IPv4 entries also match the IPv6 forms that carry an IPv4 address — IPv4-mapped, IPv4-compatible and IPv4-translated addresses, the NAT64 well-known prefix (`64:ff9b::/96`) and 6to4 (`2002::/16`) are judged by the IPv4 address they embed. The local-use NAT64 prefix `64:ff9b:1::/48` and network-specific prefixes are not decoded — their layout (RFC 6052 allows the IPv4 in several positions) can't be recognised from the address alone; on such a network, list the prefix's translations of the ranges you deny (e.g. `<prefix>::a00:0/104` for `10.0.0.0/8`). Addresses that reach this host without being assigned to it — a cloud instance's 1:1-NAT public address, a router port-forward, a container or VM host-gateway alias — are not covered automatically; list them in `deniedResolvedAddresses`.

What the check leaves alone: allowlist entries that **are** IP literals (allow-listing `127.0.0.1:3000` is an explicit choice) — and, by the same token, a hostname may resolve to an otherwise-denied address when that IP literal (on that port) is itself in `allowedDomains`, since reaching it by name grants nothing the literal entry does not (an IP literal in `deniedDomains` still wins, exactly as it does for a literal request). So a dev setup where `myapp.test` maps to a local server via `/etc/hosts` allow-lists `["myapp.test", "127.0.0.1:3000"]`; there is no separate carve-out list. `localhost` and names under `.localhost` resolve to loopback (or an allow-listed literal) and nothing else. The check is not evaluated for connections routed through `parentProxy` (including one picked up from `HTTP_PROXY` / `HTTPS_PROXY` in srt's own environment) or `mitmProxy` — that hop resolves the name and owns its own address policy — and it only governs what the proxy dials: on macOS, `allowLocalBinding` separately lets the sandboxed process connect to loopback ports without going through the proxy at all.

- `network.deniedResolvedAddresses` - Extra IP addresses / CIDR ranges (IPv4 or IPv6, unbracketed, any port) that allowed hostnames must not resolve to. Private-use space is not denied by default because allow-listing an intranet hostname is legitimate; list it here when allow-listed names must stay out of it, e.g. `["10.0.0.0/8", "172.16.0.0/12", "192.168.0.0/16", "100.64.0.0/10", "fc00::/7"]`. List IPv4 and IPv6 ranges separately — an IPv6 range broad enough to cover the IPv4-mapped block (`::ffff:0:0/96`), such as `::/0`, matches IPv4 answers on some runtimes but not others, so do not rely on it to deny IPv4.

**TLS termination** (`network.tlsTerminate`, experimental): when set, HTTPS CONNECTs are terminated in-process so SRT can see (and filter, via `network.filterRequest`) the decrypted requests. The sandboxed process is pointed at a trust bundle containing the MITM CA (`caCertPath`/`caKeyPath`, or an ephemeral CA if omitted) plus the host's regular roots, so proxy-minted certificates and real upstream certificates both verify. It needs Node, or Bun 1.4 or later; on an older Bun, `SandboxManager.initialize` throws. See [TLS Termination](#tls-termination) for how it works, its limits, and what changed from the per-tunnel listener it replaced.

- `network.tlsTerminate.excludeDomains` - Domain patterns (same syntax as `allowedDomains`) that are **not** terminated. Matching CONNECTs are tunnelled opaquely instead: they are still subject to the domain allowlist, but the client inside the sandbox completes its own TLS handshake with the real upstream, and `filterRequest` / credential injection do not apply to their HTTPS traffic. Use this for the two cases TLS termination fundamentally breaks:
  - **mTLS upstreams** - only the in-sandbox client holds the client certificate, so the proxy cannot re-originate the connection on its behalf.
  - **Certificate-pinning clients** - clients that verify the upstream's identity themselves (custom CAs, SAN pinning) and reject the MITM certificate.
- `network.tlsTerminate.extraCaCertPaths` - Paths to PEM CA certificate files appended to that trust bundle, after the MITM CA and the host's regular roots. Excluded (non-terminated) hosts are verified by the client inside the sandbox, and the trust env vars SRT sets (`SSL_CERT_FILE`, `GIT_SSL_CAINFO`, ...) _replace_ each tool's own trust configuration, so a site-local root (e.g. an internal mTLS CA) must be in the bundle or those hosts can never be verified. Only the `CERTIFICATE` blocks of each file are copied into the bundle (anything else, e.g. a private key in a combined PEM, is never exposed to the sandbox); files that are missing, unreadable, or contain no PEM `CERTIFICATE` block are skipped, so it is safe to list paths that exist on only some hosts.
- `network.tlsTerminate.maxTunnels` - At most this many CONNECT tunnels are TLS-terminated at once (integer, 1 to 65536, default 256). Past it a CONNECT is answered `503` with `X-Proxy-Error: too-many-tunnels`, and the refusal is recorded as a violation, once per command until half the slots are free again. A tunnel holds its slot from its CONNECT until it closes, so idle keep-alive tunnels count until they are [closed](#tls-termination). The slot is taken before the client's first bytes are seen, so at the cap a non-TLS CONNECT (such as SSH) to a host that would be terminated is refused too; one that turns out not to carry TLS frees its slot. Hosts in `excludeDomains` do not count.
- `network.tlsTerminate.handshakeTimeoutMs` - A tunnel to be terminated must finish its TLS handshake within this many milliseconds of its CONNECT (integer, 100 to 600000, default 10000), or it is closed and its slot freed. A CONNECT whose client sends nothing is closed at the deadline too. A tunnel past its handshake is never timed out by it.

These two are read at each CONNECT, so `updateConfig` changes them for the tunnels that follow.

```json
{
  "network": {
    "allowedDomains": ["*.example.com", "internal-mtls.example.net"],
    "deniedDomains": [],
    "tlsTerminate": {
      "excludeDomains": ["internal-mtls.example.net"],
      "extraCaCertPaths": ["/etc/internal-mtls-roots.pem"]
    }
  }
}
```

**Rules on requests.** These lists are named and written like the filesystem's. A read is a `GET` or `HEAD` request with no body, and anything else is a write. A write gets an answer too, so `allowWrite` covers reads, and `askRead` and `denyRead` cover writes.

```json
{
  "network": {
    "allowedDomains": [],
    "deniedDomains": [],
    "tlsTerminate": {},
    "allowRead": ["docs.example.com"],
    "allowWrite": ["git.example.com"],
    "denyWrite": [
      "git.example.com/admin",
      {
        "path": "git.example.com/**/git-receive-pack",
        "unless": ["git.example.com/my-org"],
        "reason": "Push to my-org only"
      }
    ]
  }
}
```

- An entry is a host as in `allowedDomains`, then an optional path with the filesystem's globs. In the ask and deny lists a host takes `*` anywhere (`*-upload.example.com`), and a `*` in the path matches `/` too, as a segment can hold `%2F`. The path is matched decoded, in any letter case and without the query. An entry covers what is under it, except a glob in an allow list or in `unless`, which matches exactly.
- A deny beats an ask, and an ask beats an allow. Unlike for files, `allowRead` doesn't reopen `denyRead`: exceptions go in `unless`.
- A host in `allowRead` or `allowWrite` needs no `allowedDomains` entry, but masked credentials still go by `allowedDomains`. A request to it that neither list covers is asked about, whatever `allowedDomains` says.
- A host whose requests a rule has to read is refused unless `tlsTerminate` was set when the proxy started and `excludeDomains` leaves the host out. A tunnel to it that hides the requests, such as SSH or SOCKS, is asked about, or refused where a deny rule names the host.
- Library consumers answer what is asked with `network.ruleCallbacks.ask`, and judge an entry's `when` with `ruleCallbacks.holds`. Without them, both are refused.

**Request rewriting** (with `network.filterRequest`, set by library consumers): an allow decision may also carry header edits (`removeHeaders`, `setHeaders`) and an `onResponse` observer, and a deny decision may choose its status (403 by default). These options are read when the proxy starts; `updateConfig` does not change them.

- `network.allowPlaintextHeaderSet` - Let an allow decision set headers on plain-HTTP requests. Off by default: a header set there would travel in cleartext, so while it is off an allow decision that carries `setHeaders` is refused with 403, and nothing is forwarded, for every request the proxy receives in cleartext (an absolute `https://` URI included). An allow without `setHeaders` is unaffected and removals always apply. The callback's second argument reports `scheme: 'http'` for these requests.
- `network.stripResponseHeaders` - Response headers never passed back to the sandboxed client, matched case-insensitively with `-`, `_` and `.` folded (e.g. `["set-cookie"]`).
- `network.refuseOpaqueTunnels` - Refuse every tunnel `filterRequest` cannot see into: an HTTP CONNECT that would not be TLS-terminated or carries no TLS, and every SOCKS CONNECT. Requires `tlsTerminate` to serve HTTPS at all, and stops CONNECT-carried SSH (such as `GIT_SSH_COMMAND`) through the proxy. Refusals are recorded as violations.
- `network.requireHostMatch` - Answer 421 to a request whose Host header, TLS server name or absolute-form authority does not name the host and port it is sent to, before `filterRequest` is asked. Refusals are recorded as violations.
- `network.ambiguousRequestTarget` - What becomes of a request whose target is ambiguous: normalised (dot segments and `%2e` resolved, `\` in the path read as `/`, a run of leading slashes collapsed to one) it names another path than as the client spelled it. Upstreams differ in how they read such a spelling, so a policy that judged one reading can be got around through another.
  - `"refuse"` (default) - Answered 400 with `X-Proxy-Error: ambiguous-request-target` before `filterRequest` is asked. Nothing is forwarded, and the refusal is recorded as a violation.
  - `"asSpelled"` - Forwarded as the client spelled it. The caller takes on that its `filterRequest` holds for every reading an upstream may make of the spelling: `/public/../admin` is `/admin` to one that resolves it, `/admin/../public/x` is under `/admin/` to one that does not, and `/a\b/../admin`, normalised `/a/admin`, is `/admin` to one that keeps the `\`. Needs Node, or Bun 1.4 or later: an older Bun's HTTP client resolves dot segments on the way out.
  - `"normalize"` - Forwarded normalised. A signature that covers the path no longer verifies (or, where the proxy re-signs for a masked AWS credential, is valid for the other path), and an upstream that takes the path literally, such as an object store where `a/../b` is a key, acts on another resource than the client named.

While `filterRequest` is set, on plain HTTP and inside a terminated tunnel, the target goes upstream byte for byte as the client spelled it, without a fragment (except under `"normalize"`), and the callback's second argument carries both forms, `requestTarget` as spelled and `normalizedRequestTarget`, and `requestTargetIsAmbiguous`: under `"asSpelled"` a callback can refuse an ambiguous target itself, for the hosts and with the status it chooses. `request.url` is a parsed URL, so, as in earlier releases, its path has dot segments already resolved and is not the spelling. Not ambiguous, and forwarded as spelled: `//` after the first segment, `%2F`, `;` parameters, dots in the query, a character the URL parser would only escape (`{`, `"`, `'`), and an empty query. A byte outside ASCII, which only Bun's listener for plain HTTP lets through, is percent-encoded in `requestTarget` and on the wire, as in earlier releases. A `#` and what follows it are cut off first, in every mode: a fragment is no part of a request target, but some clients leave it in the absolute form they send a proxy, and upstreams differ in what they make of one. So the callback, a signature, the upstream and a violation line all get the target without it; `%23` is data and stays.

Answered 400 in every mode, and recorded as a violation: a target that is not origin form, an absolute `http(s)` URI, or `*` for `OPTIONS`; and one with bytes that are not UTF-8, which the runtime has replaced by the time the proxy reads them. So is, inside a terminated tunnel and with or without `filterRequest`, a request the runtime's own HTTP parser refuses, which ends the tunnel: a raw byte outside ASCII in the target (`/café` has to be sent as `/caf%C3%A9`), a space, a malformed header.

While `filterRequest` is set, `TRACE` and `TRACK` requests are answered 405 before it is asked, on plain HTTP and inside a terminated tunnel, because their response would echo a header the decision set back to the client. Node's and Bun 1.4's HTTP parsers already answer `TRACK` 400 before the proxy sees it; under Bun 1.3 the connection is closed without an answer. Refusals are recorded as violations.

**Unix Socket Settings** (platform-specific behavior):

| Setting                        | macOS                     | Linux                                    |
| ------------------------------ | ------------------------- | ---------------------------------------- |
| `allowUnixSockets: string[]`   | Allowlist of socket paths | _Ignored_ (seccomp can't filter by path) |
| `allowAllUnixSockets: boolean` | Allow all sockets         | Disable seccomp blocking                 |

Unix sockets are **blocked by default** on both platforms.

- **macOS**: Use `allowUnixSockets` to allow specific paths (e.g., `["/var/run/docker.sock"]`), or `allowAllUnixSockets: true` to allow all.
- **Linux**: Blocking uses seccomp filters (x64/arm64 only). If seccomp isn't available, sockets are unrestricted and a warning is shown. Use `allowAllUnixSockets: true` to explicitly disable blocking.

#### Filesystem Configuration

Uses two different patterns:

**Read restrictions** (deny-then-allow pattern) - all reads allowed by default:

- `filesystem.denyRead` - Array of paths to deny read access. Empty array = full read access.
- `filesystem.allowRead` - Array of paths to re-allow read access within denied regions (takes precedence over denyRead). **Note:** this is the opposite of write, where `denyWrite` takes precedence over `allowWrite`.

**Write restrictions** (allow-only pattern) - all writes denied by default:

- `filesystem.allowWrite` - Array of paths to allow write access. Empty array = no write access.
- `filesystem.denyWrite` - Array of paths to deny write access within allowed paths (takes precedence over allowWrite)

A few paths are writable without being listed: the child's stdio and `/tmp/claude`, and as a convenience `~/.npm/_logs` and `~/.claude/debug`. Those two home directories are dropped when a `denyRead` entry covers them (and kept when an `allowRead` entry beneath that deny re-opens them), so list them in `allowWrite` if you want them writable under a home read-deny.

**Path Syntax (macOS):**

Paths support git-style glob patterns on macOS, similar to `.gitignore` syntax:

- `*` - Matches any characters except `/` (e.g., `*.ts` matches `foo.ts` but not `foo/bar.ts`)
- `**` - Matches any characters including `/` (e.g., `src/**/*.ts` matches all `.ts` files in `src/`)
- `?` - Matches any single character except `/` (e.g., `file?.txt` matches `file1.txt`)
- `[abc]` - Matches any character in the set (e.g., `file[0-9].txt` matches `file3.txt`). Whatever stands between the brackets is a member, a `*` or a `?` too (`[*]` matches a `*` in a name). Brackets that spell no set, because a range in them runs backwards (`[user-id]`, `backup[2024-01-15]`) or there is nothing in them (`list[].ts`), are the text they are, on every platform; the rest of the entry is still a pattern (`app/**/[user-id]/*.env`)

Examples:

- `"allowWrite": ["src/"]` - Allow write to entire `src/` directory
- `"allowWrite": ["src/**/*.ts"]` - Allow write to all `.ts` files in `src/` and subdirectories
- `"denyRead": ["~/.ssh"]` - Deny read to SSH directory
- `"denyRead": ["/Users"], "allowRead": ["."]` - Deny read to all of `/Users`, but re-allow the current directory
- `"denyWrite": [".env"]` - Deny write to `.env` file (even if current directory is allowed)

**Path Syntax (Linux):**

bubblewrap binds concrete paths, so glob support is narrower than on macOS:

- `allowWrite` / `denyWrite` take literal paths. A trailing `/**` is dropped (`src/**` means `src`); any other glob pattern there is skipped, unless the entry is also the name of a path that exists (see "All platforms" below), and then that path is what is applied.
- `denyRead` / `allowRead` accept the same glob syntax as macOS, expanded to the entries that exist when the command is wrapped, so a file that appears later is not covered. The pattern needs a literal directory to start from (a relative pattern starts at the current directory): one with a wildcard in its first path component, such as `/**/*.pem` or `/opt*/keys/**`, is skipped on Linux. **A skipped pattern hides nothing**: as a `denyRead`, or as the path of a `mode: "deny"` credential file, it leaves every file it matches readable. `SandboxManager.getLinuxGlobPatternWarnings()` returns each such entry as configured, after the write patterns above, for the embedder to show; the only other sign is a line under `SRT_DEBUG`. Only directories the pattern can match beneath are listed (`certs/*.pem` lists `certs` alone).
- A directory matched by a `denyRead` pattern ending in `/**` that holds at least one entry when the command is wrapped becomes one tmpfs mount, like a directory listed in `denyRead` literally: inside the sandbox it is an EMPTY WRITABLE directory, so a command that used to write through a read-denied `build/` still writes, into the tmpfs, and loses that output when the command exits. A file added to the directory on the host afterwards is hidden too. A matched directory that is empty when the command is wrapped gets no mount (a matched symlink to a directory always gets one, on the directory it leads to). An `allowRead` beneath a mounted directory is bound back over the tmpfs, but each entry beneath it that the pattern matches keeps its own mask: under a `/**` pattern that is every entry there, so only what is created beneath the `allowRead` later is readable.
- A directory the expansion cannot list is denied as a whole, and nothing is bound back beneath the mount that hides it, `allowRead` and `allowWrite` paths included: what the pattern matches under them cannot be found. So is an entry that may be a directory for all the expansion can learn: one the file system lists without a type and that cannot be looked at either. A `denyRead` entry that cannot be inspected (its parent directory is readable but not searchable, say), or that leads to `/`, hides the nearest directory above it instead, in the same way.
- Symlinked directories are descended. A directory is listed once for each way the pattern can carry on beneath it, however many links lead to it, so the cost of the expansion follows the size of the tree and the length of the pattern, not the number or length of the names its links offer; what is found through a link is reported, and denied, where it really is. A link that leads back up the tree (to the directory holding it or above, or to the pattern's starting directory or above) is not descended. A `**` written against other text (`**.pem`, `a**/x`) and a bracket expression that can match `/` span directories as they do on macOS, through symlinked directories too. Every `denyRead` mount goes where the path really is (bubblewrap 0.12 and later refuse to mount on a symlink), so an entry reached through a symlink is denied under every name that leads to it; a link back up the tree is not descended, and denies what it reaches only when it is itself a match, which denies all of it, as a literal deny of the link would. A link that resolves to nothing is skipped. A link whose target cannot be looked at (a directory above the target is not searchable, say) is not followed: when the pattern would continue through it rather than match it, nothing is denied for it and what lies behind it is not masked. A link of that kind that is itself a match is still denied, under its own spelling. `allowRead` globs are not expanded through symlinks: they match the link itself.
- An `allowRead` or `allowWrite` path is bound back over a denied directory only where it really is, so no directory shows under a second name inside the sandbox.
- `denyRead: ["/"]` denies each directory in `/` (`/proc`, `/dev` and `/sys` aside); a symlink there (`/bin`, `/lib` on a usr-merged system) gets no mount of its own, because what it leads to is denied together with the directory that holds it.

Examples:

- `"allowWrite": ["src/"]` - Allow write to `src/` directory
- `"denyRead": ["/home/user/.ssh"]` - Deny read to SSH directory
- `"denyRead": ["**/build/**"]` - Deny read to every `build/` directory under the current directory
- `"denyRead": ["/home"], "allowRead": ["."]` - Deny read to all of `/home`, but re-allow the current directory

**All platforms:**

- Paths can be absolute (e.g., `/home/user/.ssh`) or relative to the current working directory (e.g., `./src`)
- `~` expands to the user's home directory
- A deny glob must not end in a separator: the separator becomes part of the compiled pattern, so the pattern can match no path. `denyRead`, `denyWrite` and a `mode: "deny"` credential file reject such an entry at config validation — write `/data/*`, or add a `**` segment to match at any depth.
- A directory may have `*`, `?`, `[` or `]` in its name (`[WIP] project`, `notes (draft?)`). An entry with those characters is read as a pattern, as described above, and **also** as the path it spells when the part of it that holds those characters exists on disk. With a folder `/work/[WIP] project` there, `/work/[WIP] project/keep` is both the pattern and the path, and `/work/[WIP] project/**/.env` is both the pattern and the pattern `**/.env` beneath that folder. A deny covers every reading and an allow allows every reading. What exists is looked at when the command is wrapped (on Windows, at `initialize()`), so a folder created later counts from the next command on (on Windows, from the next `initialize()`). For a deny, a symbolic link of that name counts as existing, and so does a path that cannot be looked at, whatever the entry: beneath a directory that cannot be searched when the command is wrapped, an ordinary pattern such as `/locked/*.pem` is also taken for the path it spells, and denied like any path there that cannot be looked at. For an allow the path has to be there as itself: if any component, from the first one with such a character on, is a symbolic link, the entry is a pattern only.
- A `*` or `?` in a folder's name also matches itself as a pattern, and so do a `[` or `]` without its partner and brackets that spell no set, so inside `build*`, `notes (draft?)` or `[user-id]` the pattern reading of an entry finds the path too. That shows in a deny ending in `/**`: it is applied as the pattern it is, under which on Linux every entry beneath the directory keeps its own mask (see above) and an `allowRead` beneath it opens only what is created later. Write such a deny without the `/**`.
- To name a path and nothing else, write `{ "path": "/work/*.env", "literal": true }` in place of the string. Such an entry is never a pattern, whether or not the path exists, so it can deny a file that is not there yet in a folder that is not there yet. `~` and relative paths are resolved as for a string, symbolic links are followed as for any path without such characters (a marked allow has no check for them), and a `/**` at the end is part of the name. `denyRead`, `allowRead`, `allowWrite` and `denyWrite` take this form; `credentials.files` does not. An object without `"literal": true`, or with any other key, is rejected.
- Not covered: on Linux, `allowWrite` and `denyWrite` still take no patterns, so a pattern beneath such a folder is skipped there, and `getLinuxGlobPatternWarnings()` still names every write entry with those characters that is not marked, and every read entry whose pattern is skipped, whether or not it is applied as a path. On Linux, a `denyRead` for a path that does not exist when the command is wrapped hides nothing in that command, marked or not. On Linux, the violation monitor takes its lists at `initialize()`: a folder created later counts for the commands wrapped after it, and the monitor does not learn of it. On macOS, an allow that is also the name of a path allows everything beneath that path, as any name does, where its pattern allows only what it matches: under `allowWrite: ["/work/*"]` a command can create a folder named `*` in `/work`, or rename one to that, and from the next command on write everything in it (under `allowRead`, read everything in it, whatever a `denyRead` pattern covers there). On Windows, `*` and `?` cannot be part of a name, so a marked path that holds one is skipped, and a UNC pattern is read as a pattern only, because finding out what exists would mean asking the share.
- For embedders: the four lists of `SandboxRuntimeConfig` are of type `FilesystemPathEntry[]`, which is `(string | { path: string; literal: true })[]`, and `getConfig()` gives entries back in the form they were given. Code that reads an entry as a string stops compiling; `typeof entry === 'string' ? entry : entry.path` is its path. Three things change without a compile error. A list joined into text prints `[object Object]` for a marked entry. `getFsReadConfig()` and `getFsWriteConfig()` carry marked entries in `literalDenyOnly`, `literalAllowWithinDeny`, `literalAllowOnly` and `literalDenyWithinAllow`, each of which may be absent when it has no entries, so hand those objects on whole instead of rebuilding them from `denyOnly` and `allowOnly`; `writeRootsOf(getFsWriteConfig())` is every path the command may write. And an empty `denyOnly` no longer means that nothing is read-denied. `getDefaultWritePaths()` and `expandWindowsFsPaths()` take the lists as configured. `wrapCommandWithSandboxLinux()` takes every path it is handed for a name, as bubblewrap does, and skips a string in `allowOnly` that has such characters and is not the name of a path by the rule above.

#### Other Configuration

- `ignoreViolations` - Object mapping command patterns to arrays of paths where violations should be ignored
- `enableWeakerNestedSandbox` - Enable weaker sandbox mode for Docker environments (boolean, default: false)
- `allowNestedUserNamespaces` - Linux: let the sandboxed command create user namespaces of its own (boolean, default: false). By default it cannot: see "The command stays in the namespaces made for it" under Platform-Specific Dependencies. Turn it on only where the commands run have to sandbox themselves that way (a browser with its namespace sandbox, rootless podman or buildah, a nested bubblewrap, `unshare -r` in a build script), and treat `denyWrite` and the mandatory denies as not holding against any command run under it. It can be given for a single command, in the configuration passed to `wrapWithSandbox`.
- `javaAgentJarPath` - macOS/Linux: absolute path to `srt-proxy-agent.jar`, the JVM agent injected via `JAVA_TOOL_OPTIONS` (see "JVM tools" under Network Isolation). Only needed by consumers that bundle sandbox-runtime and ship the jar separately; a normal npm install finds it under `vendor/java-proxy-agent/`.
- `enableWeakerNetworkIsolation` - Allow access to `com.apple.trustd.agent` in the macOS sandbox (boolean, default: false). This is needed for Go programs (`gh`, `gcloud`, `terraform`, `kubectl`, etc.) to verify TLS certificates when using `httpProxyPort` with a MITM proxy and custom CA. **Security warning:** enabling this opens a potential data exfiltration vector through the trustd service.
- `allowPty` - macOS only: allow pseudo-terminal operations (boolean, default: false). The seatbelt profile then carries `(allow pseudo-tty)` plus read, write and `ioctl` on `/dev/ptmx` and `/dev/ttys*`, which a command that allocates a pty of its own needs. Not read on Linux or Windows.
- `bwrapPath` - Linux only: absolute path to the `bwrap` (bubblewrap) binary, used instead of resolving `bwrap` on `PATH`. A path that is not executable is a dependency error, and no `PATH` lookup is tried after it.
- `socatPath` - Linux only: absolute path to the `socat` binary, used instead of resolving `socat` on `PATH`, with the same rule for a path that is not executable.
- `seccomp` - Linux only: `applyPath` points at the `apply-seccomp` binary to use instead of the packaged one, which is still used when nothing exists at that path. `argv0` invokes it as a multicall binary that dispatches on the `ARGV0` environment variable; `applyPath` is then used verbatim (no existence check) and must resolve inside the bubblewrap namespace.
- `ripgrep` - Linux only: how to invoke ripgrep for the deny-path scan (default: `{ "command": "rg" }`). `args` are passed before srt's own arguments, and `argv0` overrides `argv[0]` for a multicall binary.
- `git.safeDirectories` - Directories git should treat as `safe.directory` inside the sandbox, where the working tree is owned by another user — the repository top level when the command runs from a subdirectory, say. Injected through `GIT_CONFIG_*` environment variables, and it grants no write access of its own.
- `credentials` - Environment variables (`credentials.envVars`) and files (`credentials.files`) the sandboxed command must not read the real values of. `mode: "deny"` withholds the value; `mode: "mask"` puts a sentinel in its place inside the sandbox and has the proxy substitute the real value back on egress to the hosts that entry's `injectHosts` lists (default: `network.allowedDomains`). Masking requires `network.tlsTerminate`, so the real value only leaves over a verified TLS connection, unless `credentials.allowPlaintextInject` opts out. Files are masked on Linux only; macOS denies a masked file instead.
- `allowAppleEvents` - Allow sending Apple Events and Launch Services open requests from the macOS sandbox (boolean, default: false). Without this, commands like `open`, `osascript`, and anything that opens URLs or scripts other apps via AppleScript fail with AppleScript error `-600` ("Application isn't running") or LaunchServices errors (`-10822`, `-54`). **Security warning:** enabling this means the sandbox no longer provides code-execution isolation. A sandboxed command can launch other applications via `open` with no user prompt, and anything it launches runs outside the sandbox's filesystem and network restrictions; scripting already-running apps via Apple Events is additionally gated by the user's per-app TCC automation consent. Embedders should only source this option from trusted user-level configuration — never from project-local files in a checked-out repository, which would let an attacker-authored project elevate its own sandbox permissions.
- `default` - `"deny"` (default) or `"allow"`: what happens to whatever no section names. `"allow"` is macOS only and needs `network.default: "deny"`, the only value that key takes. It restricts only the network, and the ways a command could get another program to use it: Apple Events, Launch Services, launchd jobs, Mach services, mounts, signals, raw packets, Unix sockets and typing into the terminal. Everything else is allowed, unless `filesystem.default` is `"deny"`, which keeps the full sandbox. Commands get a `TMPDIR` of their own under `/private/tmp`, where they may create Unix sockets, and `tmux` starts a server there. `NODE_USE_ENV_PROXY=1` is set, so that Node's `fetch` uses the proxy. That needs Node 22.21 or later, or 24.5 or later: an older Node's `fetch` ignores the proxy and fails. A command wrapped with filesystem lists or credential env rules of its own keeps the default profile. When SRT itself runs inside any SRT sandbox (`SANDBOX_RUNTIME` is set and macOS refuses a second profile), the command runs under the outer one, so only the outer sandbox's rules apply. **Security warning:** this stops a command from reaching other hosts, not from writing a file that later runs outside the sandbox, such as a shell startup file.
- `filesystem.default` - `"deny"` or `"allow"`, falling back to the top-level `default`: whether a path that no list names is writable. Reads are allowed either way. With `"allow"` (macOS and Linux), `denyRead` and `denyWrite` apply and the mandatory deny paths do not, so list what must stay as it is, such as the embedder's own settings, or the folder of a socket whose server runs what it is sent. On macOS a `denyWrite` path also holds through a linked folder. `filesystem.disabled: true` is unchanged and still ignores every list, and `disabled: false` wins over `"allow"`.

### Common Configuration Recipes

**Restrict only the network** (macOS):

```json
{
  "default": "allow",
  "network": {
    "default": "deny",
    "allowedDomains": ["github.com"],
    "deniedDomains": []
  },
  "filesystem": { "denyRead": [], "allowWrite": [], "denyWrite": ["~/.aws"] }
}
```

**Allow GitHub access** (all necessary endpoints):

```json
{
  "network": {
    "allowedDomains": [
      "github.com",
      "*.github.com",
      "lfs.github.com",
      "api.github.com"
    ],
    "deniedDomains": []
  },
  "filesystem": {
    "denyRead": [],
    "allowWrite": ["."],
    "denyWrite": []
  }
}
```

**Restrict to specific directories:**

```json
{
  "network": {
    "allowedDomains": [],
    "deniedDomains": []
  },
  "filesystem": {
    "denyRead": ["~/.ssh"],
    "allowWrite": [".", "src/", "test/"],
    "denyWrite": [".env", "secrets/"]
  }
}
```

**Workspace-only filesystem access** (deny reads outside the workspace):

```json
{
  "network": {
    "allowedDomains": [],
    "deniedDomains": []
  },
  "filesystem": {
    "denyRead": ["/Users"],
    "allowRead": ["."],
    "allowWrite": ["."],
    "denyWrite": []
  }
}
```

This denies reading anything under `/Users` (or `/home` on Linux), then re-allows the current working directory. System paths (`/usr`, `/lib`, etc.) remain readable.

### Common Issues and Tips

**Running Jest:** Use `--no-watchman` flag to avoid sandbox violations:

```bash
srt "jest --no-watchman"
```

Watchman accesses files outside the sandbox boundaries, which will trigger permission errors. Disabling it allows Jest to run with the built-in file watcher instead.

**Exit status under zsh (Linux):** From the first release after v0.0.77, a wrap that restricts the network reports the wrapped command's own exit status when `binShell` is zsh. Up to v0.0.77 a failing command could report 0 there: the wrapper's cleanup trap ended with a bare `exit`, which zsh resolves to the status of the trap's last command. bash (the default) and dash were not affected.

**zod 4 in the same dependency tree:** The `zod` dependency range is `^3.25.0`. The library imports `zod/v3`, which exists from zod 3.25 on, so that it keeps the v3 API where a dependency tree resolves `zod` to version 4.

## Platform Support

- **macOS**: Uses `sandbox-exec` with custom profiles (no additional dependencies)
- **Linux**: Uses `bubblewrap` (bwrap) for containerization
- **Windows**: Alpha — uses a bundled `srt-win.exe` helper (no additional dependencies). See [Windows (alpha)](#windows-alpha) below for setup, security model, and known limitations

### Platform-Specific Dependencies

**Linux requires:**

- `bubblewrap` - Container runtime
  - Ubuntu/Debian: `apt-get install bubblewrap`
  - Fedora: `dnf install bubblewrap`
  - Arch: `pacman -S bubblewrap`
- `socat` - Socket relay for proxy bridging
  - Ubuntu/Debian: `apt-get install socat`
  - Fedora: `dnf install socat`
  - Arch: `pacman -S socat`
- `ripgrep` - Fast search tool for deny path detection
  - Ubuntu/Debian: `apt-get install ripgrep`
  - Fedora: `dnf install ripgrep`
  - Arch: `pacman -S ripgrep`

**Supported bubblewrap versions:** 0.4.0 and later, except that one thing needs 0.5.0 or newer, a change to how bubblewrap prepares the mount point for a file bind: a `denyRead` entry or credential mask naming a path that is not a regular file — a fifo, a socket, a device node — cannot be applied on an older bubblewrap, which creates a file at the destination instead of binding over what is there (that fails on a read-only mount and blocks on a fifo). `checkDependencies()` runs `bwrap --version` (once for each path of `bwrap`: the answer, or that there was none, is kept for the life of the process) and returns a warning naming the version it found when bubblewrap is older than 0.5.0; it is a warning, not a refusal. CI runs the whole suite against the bubblewrap Ubuntu ships and against 0.12.0, and the Linux mount-plan suites against 0.4.1 as well.

**Ubuntu 24.04+ note:** These releases enable `kernel.apparmor_restrict_unprivileged_userns` by default, which allows `unshare(CLONE_NEWUSER)` but strips capabilities from the resulting namespace. Both bubblewrap and the seccomp isolation layer need capability-bearing user namespaces. Disable the restriction with:

```bash
sudo sysctl -w kernel.apparmor_restrict_unprivileged_userns=0
```

or add an AppArmor profile that grants `userns` to the relevant binaries.

**Running as root:** a caller with euid 0 needs `CAP_SETFCAP` in its capability bounding set. Bubblewrap's user namespace maps the caller's uid, and Linux 5.12 — and the older distribution kernels that backported the change — lets a namespace map uid 0 only when its creator held that capability; the seccomp isolation layer's nested namespace has the same requirement. Without it every sandboxed command fails with `Operation not permitted` while writing a uid map, and `initialize()` refuses to start once bubblewrap has confirmed it. Grant the capability to the calling process — it is in Docker's default set, but `capsh --drop=cap_setfcap` and a tightened `CapabilityBoundingSet=` remove it — or run as a non-root user, for which none of this applies. The bounding set is what counts, because bubblewrap is reached by `execve` and the kernel recomputes a root caller's permitted set from it.

Prefer a non-root caller where there is the choice. Under the seccomp isolation layer a root caller's command still holds a full capability set inside the helper's nested user namespace, which is identity-mapped to the caller's uid 0; what holds the filesystem policy there is the helper's namespaces filter (next paragraph), not the command's capabilities: the nested namespace's copies of the mounts are locked, which refuses the unmount of any one deny but not the whole tree being moved aside with `pivot_root`. A non-root caller's command holds no capabilities at all.

**The command stays in the namespaces made for it.** Every write deny on Linux is a read-only bind mount, and a bind protects a path only in the mount namespace it was made in. Creating a user namespace takes no capability and gives its creator a full capability set over a private copy of the mount tree, from which the binds can be removed; so a sandboxed command may not create one. The seccomp isolation layer enforces that with a second filter beside the Unix-socket one, which refuses `unshare` and `clone` with the user-namespace or the mount-namespace flag, `setns`, `mount`, `umount2`, `pivot_root` and the newer mount calls (`EPERM`), and `clone3` (`ENOSYS`, which sends libc and the language runtimes to `clone`), and with `user.max_user_namespaces` set to zero in the helper's own user namespace.

What stops working as a result is whatever sandboxes itself with user namespaces: Chromium's and Electron's namespace sandbox, rootless podman and buildah, a nested bubblewrap or `srt`, `unshare -r` in a build script. They fail with `EPERM` (`unshare: unshare failed: Operation not permitted`); a nested bubblewrap blames a kernel setting and suggests a `sysctl`, which does not apply here. A root caller's command also loses `mount`, `umount` and `setns` for purposes of its own (`unshare -m`, `nsenter`, `ip netns exec`), and a direct `clone3` call has no fallback. The cure is `allowNestedUserNamespaces: true`, at the price stated under that option. Known limits:

- With no seccomp helper in the chain (`allowAllUnixSockets`, or no helper for the architecture) bubblewrap is given `--disable-userns` instead, which refuses a new user namespace (`ENOSPC`, `No space left on device`) and nothing else. That needs bubblewrap 0.8.0 or later, not installed setuid, and `enableWeakerNestedSandbox` off; where it cannot be done nothing limits namespaces, and a warning is logged once per process. **So `allowAllUnixSockets` and `enableWeakerNestedSandbox` together leave the limit off,** as `allowNestedUserNamespaces` does: an application that takes its options from several sources should trust whoever may set those two as far as whoever may set that one.
- A helper built before this release (an embedder's own, through `seccomp.applyPath` or `seccomp.argv0`) imposes no limit, and nothing says so: rebuild it from this release's `vendor/seccomp-src`.

**Optional Linux dependencies (for seccomp fallback):**

The package includes pre-generated seccomp BPF filters for x86-64 and arm architectures. These dependencies are only needed if you are on a different architecture where pre-generated filters are not available:

- `gcc` or `clang` - C compiler
- `libseccomp-dev` - Seccomp library development files
  - Ubuntu/Debian: `apt-get install gcc libseccomp-dev`
  - Fedora: `dnf install gcc libseccomp-devel`
  - Arch: `pacman -S gcc libseccomp`

**macOS requires:**

- No additional dependencies.

**Windows requires:**

- No additional dependencies. The `srt-win.exe` helper (x64 and arm64) is bundled with the npm package. A one-time elevated `windows-install` step is required — see below.

## Windows (alpha)

Windows support is **alpha**. The sandboxed process runs under a dedicated `srt-sandbox` local user account, isolated from the calling user by native Windows security primitives — a Windows Filtering Platform (WFP) egress fence keyed on the sandbox account's SID, a write-restricted token, and explicit ACEs that grant or deny the sandbox access to configured filesystem paths.

### Setup

Run once per machine (self-elevates; one UAC prompt):

```powershell
npx @anthropic-ai/sandbox-runtime windows-install
```

This provisions the `srt-sandbox` local user account (with a random password stored DPAPI-encrypted in `HKLM\SOFTWARE\sandbox-runtime` — machine-wide, so fleet installs running as SYSTEM work and one user's rotation updates the copy the others read), the `sandbox-runtime-users` local group, and installs a machine-wide WFP filter set keyed on the `srt-sandbox` SID. It is **idempotent** — re-running it rotates the sandbox account's password and reconciles the filter set.

After the elevated step, the install makes **your user profile readable to sandboxed commands, except for credential stores**, as the user who ran it and without elevation; on a large profile this takes minutes the first time. It first prints one line saying so, naming the configuration files that can hold feed tokens and how to skip (`--skip-profile-grant`) or undo it (`srt-win profile forget`). See [Reading your user profile](#reading-your-user-profile) for what is readable, what is excluded, and how to restrict or remove it — and read [Shared machines](#shared-machines) before installing on a computer that more than one person uses. The sandbox works without the grant; its commands then read nothing in your profile.

**No logout is required.** The WFP filters key on the dedicated sandbox account's SID, so your own network, services, and every other principal on the machine are unaffected.

After install, `SandboxManager.initialize()` and the `srt` CLI work as on other platforms. `initialize()` verifies the sandbox account and WFP fence are live, and fails with an actionable error if not.

Programmatic install/uninstall are exported as `installWindowsSandbox()` / `uninstallWindowsSandbox()`.

**Upgrading from an earlier release: run `windows-install` once more** (one UAC prompt). It upgrades the existing install in place; nothing has to be uninstalled first, and this is the only reinstall this release asks for. The install records a setup version, and this release raises it (2 → 3) because it keeps write grants on project directories between sessions (see [the child token and kept grants](#the-child-token-and-kept-write-grants)). Until the install is re-run, `initialize()` and `checkDependencies()` report that the sandbox was set up by a different release and say to re-run the install, and nothing is granted or run. Once it has been re-run, an older release on the same machine refuses to start its sandbox, instead of running commands under a token that the kept grants were not made for. Its message also says to re-run the install; with the older release that is a downgrade, so read the next paragraph first.

**Going back to an earlier release:** run `windows-uninstall` with this release first (or `srt-win acl forget --all` as each user who ran sandboxed sessions), then install the older one. An older release's install does not know about the kept grants and does not remove them, and under its token they would let any sandboxed command write those directories. `srt-win user status` lists the directories that still carry one (`persistent_grants.roots`).

### Security model

The sandboxed command runs **as the `srt-sandbox` account**, not as the calling user. The bundled `srt-win.exe` helper does a two-hop launch: the broker calls `CreateProcessWithLogonW` to start a runner as `srt-sandbox`, and the runner spawns the target under a restricted token inside a job object. The child inherits the sandbox account's isolated profile (`%USERPROFILE%`, `%TEMP%`, `HKCU`) and a fresh environment overlaid with only the broker's `PATH` and the generated proxy variables.

Running under a distinct user SID structurally closes the surrogate-spawn class of escape (Task Scheduler, `PROC_THREAD_ATTRIBUTE_PARENT_PROCESS` onto a broker-owned process, BITS, out-of-process COM with `RunAs="Interactive User"`): any process the child manages to spawn out-of-band still carries the `srt-sandbox` SID, so the connections it makes itself remain subject to the WFP egress fence and it has no rights on the calling user's files. Traffic a system service carries for such a process is a separate matter (see [Known limitations](#known-limitations)).

**Network isolation** is a set of two WFP filters, optionally three, at each of `FWPM_LAYER_ALE_AUTH_CONNECT_V4/V6`, installed machine-wide:

- a PERMIT for loopback destinations inside the configured proxy port range (default `60080–60089`);
- optionally, a second PERMIT for loopback destinations on every port but one — absent unless installed with `--allow-loopback` (see [Local servers on Windows](#local-servers-on-windows));
- a BLOCK for any connect whose token is the `srt-sandbox` account — including an AppContainer process started under that account;

The BLOCK is keyed on the sandbox account alone, so no other process on the machine is restricted. The filtering engine attributes a connect to the token that was in effect when its socket was created; a sandboxed thread that puts another token on itself before creating a socket is therefore not recognised as `srt-sandbox`. Traffic that a system service carries on the process's behalf is not matched by these filters either (see [Known limitations](#known-limitations)).

A connection the sandboxed process makes itself reaches the internet only via the JS HTTP/SOCKS5 proxies listening in that range; a process that strips its proxy environment and connects directly is blocked at the kernel. `initialize()` proves this each session by running connects as the sandbox account — with its own token and under copies of its token with the integrity level lowered, each of the latter on a socket created before the token is assumed and on one created after — and refuses to start if any of them gets out. The connects are made under the token a sandboxed command gets; where that token does not let a lowered copy be assumed, the attempt is reported as not made (the `lowered-integrity-unprobed` residual), not as a failure. The same probe connects while impersonating the anonymous token and under a deny-only copy of its token; those are not fenced, and are reported, not refused (see [Known limitations](#known-limitations)). With loopback open, the connects that must be blocked go to the one loopback port that stays blocked (see [Local servers on Windows](#local-servers-on-windows)), and one more connect, to a loopback listener the library binds for the probe, must succeed.

The fence blocks the identities it can name and lets everything else through, which leaves two gaps for tokens a sandboxed process can put on a thread, beside the traffic that system services carry (see [Known limitations](#known-limitations)).

**Filesystem isolation** is enforced by NTFS discretionary ACLs. The `srt-sandbox` account has no inherent rights on the calling user's files, so at `initialize()` the sandbox writes **additive, inheriting explicit ACEs** — for the sandbox account, and for `allowWrite` roots for the sandbox group and an identifier of the root's own ([below](#the-child-token-and-kept-write-grants)) — and never rewrites or replaces a path's existing security descriptor:

- `filesystem.allowWrite` → an inheriting `MODIFY` ALLOW ACE (`READ|WRITE|EXECUTE|DELETE`, with `FILE_DELETE_CHILD` withheld). The sandboxed process can create, modify, and delete files inside the working tree; withholding `FILE_DELETE_CHILD` from the grant is defense-in-depth for the deny stamps below, not a guard on the tree root.
- `filesystem.allowRead` → an inheriting `READ|EXECUTE` ALLOW ACE
- `filesystem.denyRead` / `filesystem.denyWrite` → an inheriting DENY ACE on the target, plus an inheriting `FILE_DELETE_CHILD` DENY on its parent — together with the withheld `FILE_DELETE_CHILD` on the working-tree grant, this stops the sandboxed process from renaming or deleting a denied path via its parent directory
- `credentials.files` → the DENY of `denyRead`, for `mode: "deny"` and `mode: "mask"` alike: an ACL cannot redirect a read, so a masked file is unreadable inside the sandbox, as on macOS

The lists rank as on the other platforms. The ACEs set on an object come before the ones it inherits, so an `allowRead` beneath a `denyRead` directory is readable. An `allowWrite` at or beneath a `denyWrite` path grants `READ|EXECUTE` only, and an `allowRead` or `allowWrite` at or beneath a `credentials.files` entry grants nothing. "Beneath" is decided on the paths as they resolve on disk: links, junctions, 8.3 names and letter case make no difference (a UNC path is compared as spelled, whatever its case). A deny that one command brings in its `customConfig` ranks the same way against the session's grants.

`reset()` removes the ACEs this session added, except the write grants on `allowWrite` roots and the denies beneath them, which are kept for the next session ([below](#the-child-token-and-kept-write-grants)). What is removed is refcounted across this user's concurrent hosts via the per-user session DB; a crash-recovery pass on the next `initialize()` cleans up after an unclean exit. Directory targets are supported (the ACEs inherit to the whole subtree). Glob patterns are expanded to concrete paths at `initialize()` time — a matching path that appears later is not covered. A pattern is walked from the literal directory it starts with, a drive root or the root of a share included (`C:\Users*\.ssh\*`, `\\server\share\*.pem`); a `**` right below such a root lists the whole volume. In an entry without `*` or `?`, `[` and `]` are characters of the name. In a pattern they are read as a character class, as on the other platforms, and the pattern is also expanded beneath a folder that has them in its name.

### The child token and kept write grants

The sandbox account is a member of `BUILTIN\Users`, so an ordinary token for it can write wherever `Users` / `Authenticated Users` hold write access, whatever `filesystem.allowWrite` says: directories created under `C:\`, trees on data drives, `PATH` directories outside `Program Files`. The sandboxed process therefore runs under a **write-restricted token**. Its restricting SIDs are the sandbox account, `Everyone`, `RESTRICTED`, and one identifier per `allowWrite` root of the session, so those group-held write rights do not apply: only the session's `allowWrite` roots, the sandbox account's own profile, and locations writable by `Everyone` are writable. Reads are unaffected by the token.

**What does not work inside the sandbox: Schannel.** Windows does not hand TLS credentials to a restricted token, so a client that uses the operating system's TLS stack cannot complete an HTTPS handshake:

- `System32\curl.exe`
- PowerShell `Invoke-WebRequest` / `Invoke-RestMethod`
- .NET `HttpClient`, and with it `dotnet restore` / NuGet
- `winget`
- any other tool built on WinHTTP, WinINet or Schannel, including git with `http.sslBackend=schannel` and cargo, whose bundled libcurl uses Schannel on Windows

There is no workaround for these inside the sandbox: run such a tool outside it.

**What keeps working:** clients that bring their own TLS stack — Node, Python, Java, Go programs, msys2 / Git for Windows `curl` built with OpenSSL, and Git for Windows itself, which the sandbox steers to its OpenSSL backend (`http.sslBackend=openssl` in the injected git config). They take their trust roots from the environment variables described under [TLS termination](#tls-termination-on-windows). git on its OpenSSL backend reads a PEM bundle, not the Windows certificate store: a host that does not terminate TLS itself and whose network path needs a root that exists only in the store (a TLS-inspecting corporate proxy, say) must supply it by setting `GIT_SSL_CAINFO` to a PEM bundle that contains it.

**Write grants on `allowWrite` roots are kept between sessions.** Granting a directory means writing an access entry that Windows copies to every file below it, which takes time proportional to the tree — and as long again to take back. So a root is granted the first time it is used; afterwards `initialize()` reads one access list per root, and `reset()` leaves the grant in place.

- A session can write only the roots in its own `allowWrite`. Each kept root is tied to an identifier of its own, which only a session given that root carries in its token, so a session in one project cannot write another project's kept root.
- **Reads are not separated this way: any sandboxed session can read a kept root**, whether or not the root is in its lists, until the grant is removed. That includes sandboxed sessions started by other users of the same computer: the sandbox account and group are one per machine. They can read a kept root; they cannot write it.
- `denyRead` / `denyWrite` entries beneath a kept root are kept with it, and are added to but not removed by later sessions.
- Sandboxed programs cannot change the permissions of files they create under a kept root.
- The kept grants are removed by `windows-uninstall`, and by `srt-win acl forget <root>` or `srt-win acl forget --all`. `srt-win user status` lists them. For a kept root that can no longer be located (one on a removed drive, say), `srt-win acl forget --all --force` drops its record and reports it.

The library always passes `--write-restricted-token` to `srt-win exec`: there is no setting that runs a sandboxed command under the sandbox account's ordinary token. `srt-win` itself still accepts a call without the flag, and refuses it while a kept grant exists or its absence cannot be established.

`initialize()` verifies the egress fence under the write-restricted token and fails if the probe is not blocked; a passed check is remembered for the rest of the process, until the sandbox account changes (a re-install) or a session asks for the other loopback mode (`network.allowLocalBinding`). If the token cannot be created, or a command fails under it, the failure is reported: nothing retries under another token.

### Reading your user profile

Installing the sandbox makes the tool directories of your user profile readable to sandboxed commands: the places where per-user tools install themselves — `AppData\Local\Programs`, `AppData\Roaming\npm`, `go`, `.nuget` and the rest of the list below — and the configuration files the package managers read. Tools installed under the profile run, and npm, pip, NuGet, Maven, Gradle and git find your configuration, including the sign-in for a private package feed. Everything else in the profile — your documents, desktop and downloads, your projects, the data of other applications under `AppData` — stays unreadable, and the credential stores listed below are denied outright.

The read access is a grant kept on disk. `windows-install` (`installWindowsSandbox()` / `installWindowsSandboxAsync()`) applies it right after the elevated step, without elevation, as the user who ran the install and for that user's profile:

```typescript
const r = await installWindowsSandboxAsync({
  srtWin,
  profileExclude: ['.myapp'], // extra paths to keep unreadable
  onProfileGrantProgress: line => console.error(line), // "12/57 top-level item(s) done"
  profileGrantTimeoutMs: 30 * 60_000, // the default
})
// r.profileGrant: { applied: true, userSid, result } | { applied: false, reason }
```

- The elevation prompt may be answered by another (administrator) account; the grant is still made by, and for, the user whose process called the install.
- The grant is applied only when the installing process runs as the person using the session it is in. An install run as another account on someone's desktop (an administrator's elevated prompt, `runas`), as a service account (a machine-wide deployment), or where the session's owner cannot be determined, applies no grant and says why in `profileGrant.reason`. That person then runs the install, or `grantWindowsProfileRead({ srtWin })` (`srt-win profile grant`), as themselves.
- `onProfileGrantStart` receives one line describing what is about to become readable (`windowsProfileGrantNotice()`), for you to show; `windows-install` prints it.
- If the grant fails or times out, the install throws `profile_grant_failed`: the account and the filters are installed, the grant is recorded as incomplete, and the next `initialize()` finishes it, or run the install or `grantWindowsProfileRead()` again. To stop it instead, use `forgetWindowsProfileRead()`. If the grant was not attempted because sandbox sessions or commands are running, or because another profile operation is, the install throws `profile_grant_blocked_by_session` or `profile_operation_in_progress` instead: the account and the filters are installed, nothing was written, and a grant made earlier is still the current one.
- `profileInclude` (`--profile-include <path>`, repeatable) adds directories to the list — see [What is readable](#what-is-readable).
- `skipProfileGrant: true` (`windows-install --skip-profile-grant`) installs without it. The sandbox then works as it does without the grant: sessions run, and nothing in the profile is readable beyond `filesystem.allowRead`.

**The grant being there is the switch.** `initialize()` does not create it. With no grant recorded — skipped at install, or removed with `profile forget` — a session runs exactly as it would without this feature, and `SandboxManager.getWindowsProfileRead()` returns `'absent'`. With a current grant it returns `'granted'`. `initialize()` rejects, with `profile_grant_outdated`, only when a grant is recorded that cannot be relied on: its run did not finish, it was made by a release with another list of what is readable and what is excluded (a path excluded since would otherwise stay readable, and a directory dropped from the list would too) or for another profile directory, or its record is unreadable or lacks its list of exclusions. Then run `grantWindowsProfileRead()` (or `windows-install`) again, or `forgetWindowsProfileRead()` to go without.

**A release that narrows the list narrows your grant by itself.** When a grant was made with an older list, on this same profile, or a grant's own run was cut short, `initialize()` runs the grant again before the session starts, as you and without a prompt: entries that have left the list are removed, with what they handed down to everything beneath them, and any empty directories the grant created for them. This can take minutes on a large profile, once; `initialize()` gives it the same 30 minutes as the install (a run that takes longer rejects with `srt_win_timeout` and no session starts; the next start skips the trees it finished, but a single tree is walked again from its top), and `onWindowsProfileGrantProgress` in its options reports progress so you can tell the user why the session has not started. It needs no other sandbox session or command running, and rejects with `profile_grant_blocked_by_session` if one is. A recorded object that no longer exists is simply dropped, and one that has moved has its entry taken off where it now is. A run that does not finish (it fails, times out, or another session is running) makes `initialize()` reject with a typed error. A run that finishes but could not remove some entries (access denied, an unreachable volume) **does not stop the session**: `getWindowsProfileReadWarnings()` lists each path as `profile_stale_allow`, and `getWindowsProfileReadRefresh()` returns the run's result. **A path listed in that warning may stay readable to sandboxed commands until the entry is removed.** Those entries stay recorded, and `initialize()` tries them again, on those paths alone: at most every six hours, on local volumes only, and never keeping another starting session out. That attempt is stopped after about ten seconds, so an entry on a tree too large to walk in that time is not cleared at a session start and keeps its warning; `srt-win profile retry-stale` tries them all at any time. The warning is shown at every start until the entry is gone. A list that widens what is readable is never applied this way, nor is a grant made for another profile, a removal that was cut short, or a record newer than this release: those reject with `profile_grant_outdated`.

#### What is readable

The grant is read + execute for the sandbox group, never write, on these directories of your profile (`%USERPROFILE%` unless marked; `%APPDATA%` is `AppData\Roaming` and `%LOCALAPPDATA%` is `AppData\Local`, or wherever the known folders really are):

| Directory | For |
| --- | --- |
| `%LOCALAPPDATA%\Programs` | python.org's Python, Git for Windows, VS Code, Node and other per-user installs |
| `%LOCALAPPDATA%\Microsoft\WinGet` | winget packages and the links to their executables |
| `%APPDATA%\npm` | npm global installs and their shims |
| `%APPDATA%\nvm`, `%APPDATA%\fnm`, `%LOCALAPPDATA%\fnm_multishells`, `%LOCALAPPDATA%\Volta`, `%LOCALAPPDATA%\pnpm` | the Node version managers, and pnpm |
| `go`, `.dotnet`, `%LOCALAPPDATA%\Microsoft\dotnet`, `.bun`, `.deno`, `.jdks`, `pipx`, `miniconda3`, `anaconda3` | those tools' binaries and what they need |
| `.nuget` | the packages a NuGet restore fetched |
| `.rustup`, `.cargo` | the Rust toolchains; cargo's shims, registry and config (`credentials` and `credentials.toml` stay denied) |
| `.m2`, `%APPDATA%\pip`, `pip`, `%APPDATA%\NuGet`, `.gradle`, `.config\git`, `.config\pip`, `%APPDATA%\Python`, `.pyenv` | the configuration of Maven, pip, NuGet, Gradle and git (the rest of `.config` is not readable, and the credential stores under `.config` and `.gradle` stay denied); the Python user site-packages; pyenv-win's Pythons |
| `.npmrc`, `.gitconfig` | the two files of the profile directory itself that are readable |

A listed directory is granted whole, with one inheriting entry, so what a tool installs into it later is readable at once — unless an excluded path could lie beneath it (`.cargo`, `.config\git`, `.gradle`; every child of `%LOCALAPPDATA%` and of `%LOCALAPPDATA%\Microsoft`, and every application directory directly under `%LOCALAPPDATA%\Programs` and `%LOCALAPPDATA%\Microsoft\WinGet\Packages`, where an application may keep an embedded browser profile; so `Programs\nodejs`, VS Code, `pnpm` and Volta are among these): then the directory can be listed and passed through, and its children are granted one by one, each file through an entry of its own. The profile directory itself and every directory on the way to a listed or an excluded path (`AppData`, `AppData\Roaming`, `AppData\Local`, `AppData\Local\Microsoft`, …) can be listed and passed through as well; their other files are not readable.

**An unlisted directory is not readable through the grant.** Most get no entry at all. Your documents, your projects, `%APPDATA%\Code`, `%APPDATA%\Anthropic` are not readable through the grant, and they are not denied either: a session that needs one names it in `filesystem.allowRead`, or works in it as its working directory, as it would a directory outside the profile. A directory a tool keeps somewhere the list does not name can be added to the grant instead, for every session: `profileInclude: ['tools\\cargo']` to the install, `include: [...]` to `grantWindowsProfileRead()`, or `srt-win profile grant --include <path>` (repeatable; absolute, or relative to the profile). Added inclusions are recorded with the grant (`extraInclusions` in its status) and stay on later runs that do not name them; `replaceInclusions: true` (`--replace-includes`) makes the given list the whole added list. An inclusion that is an excluded path or lies inside one is refused, and so is the temporary directory or anything in it; one that lies above an excluded path is admitted and granted child by child. Nothing removes a built-in entry.

No path the exclusion list matches ever sits beneath a directory that is granted whole, so an excluded directory or file that is deleted and created again, or replaced by a rename, does not become readable. The list matches what it names and no deeper: its embedded browser rules cover `EBWebView` and `<exe>.WebView2\EBWebView` directly in an application's directory under `%LOCALAPPDATA%\Programs` and `WinGet\Packages`, not nested further (`Programs\Vendor\App\EBWebView` is not matched, and is readable if `Programs\Vendor\App` is granted whole).

**What it does not do.**

- It grants no write access. Sandboxed commands still write only where `filesystem.allowWrite` says, and the sandboxed process keeps its own `USERPROFILE`, `HOME`, `APPDATA`, `LOCALAPPDATA`, `TEMP` and `TMP` — tools write caches under those.
- It does not follow links. Junctions, symbolic links and cloud-only (placeholder) directories are skipped and reported, wherever the walk meets one, and nothing is written through one. Where a listed directory is itself a link into the profile — `.cargo` pointing at `dotfiles\.cargo`, say — the grant follows the link and grants the target in its place, whatever the target holds (the exclusions beneath it keep their denies). A link anywhere else is not followed: if `.cargo\config.toml` or `.gitconfig` is a link into a `dotfiles` directory, its target is not readable until you add it with `--include`.
- **Names in some unlisted directories can be listed.** A directory an exclusion could lie beneath is a container even when unlisted, so that its deny can be reached: every child of `%LOCALAPPDATA%` and of `%LOCALAPPDATA%\Microsoft`, because an application may keep an embedded browser profile there. Sandboxed commands can list the names of the files and folders directly inside such a directory, though not read them.
- **New items need a refresh.** Something created or replaced later directly in a directory whose children are granted one by one is not readable until `/sandbox install`, `windows-install`, `grantWindowsProfileRead()` or `srt-win profile grant` runs again, and that needs every sandbox session closed first: a tool installed after the grant under `%LOCALAPPDATA%\Programs`, an updated `node.exe` in `Programs\nodejs`, a new shim in `%LOCALAPPDATA%\pnpm`. Nothing does this by itself: `initialize()` re-runs the grant only when its state is outdated or incomplete, and such a grant still reads as current. Items created inside a directory that was granted whole are readable at once. A new directory the list does not name is never readable through the grant.
- **It is not per session, and not per user.** Once granted, any sandboxed session on the machine can read those directories of your profile, whatever its own configuration says, until the grant is removed — see [Shared machines](#shared-machines).

**Cost.** The first run sets an entry on every file under the granted directories and on the excluded ones: expect minutes on a large profile, and no other session of yours can start while it runs. A refresh reads one access list per recorded path and writes only what changed.

#### Readable files that can contain package-feed tokens

These configuration files are readable by sandboxed commands. That is deliberate — a private feed's sign-in works inside the sandbox — and it means a sandboxed command can read any token stored in them:

| File | Read by |
| --- | --- |
| `%USERPROFILE%\.npmrc` | npm |
| `%APPDATA%\pip\pip.ini`, `%USERPROFILE%\pip\pip.ini`, `%USERPROFILE%\.config\pip\pip.conf` | pip |
| `%APPDATA%\NuGet\NuGet.Config` | NuGet |
| `%USERPROFILE%\.m2\settings.xml`, `settings-security.xml`, `settings-security4.xml` | Maven. The last two are the master password files: **readable by design, so a sandboxed command can decrypt the passwords stored in `settings.xml`** |
| `%USERPROFILE%\.gradle\gradle.properties` | Gradle |
| `%USERPROFILE%\.gitconfig`, `%USERPROFILE%\.config\git\config` | git |

To keep one of them unreadable, list it in `credentials.files` or `filesystem.denyRead` (for your sessions), or exclude it from the grant (for every session — see [Restricting it](#restricting-it)).

The sandboxed process has its own profile, so a tool does not look in yours by itself. `windowsProfileReadEnv(getWindowsProfileReadStatus({ srtWin }), yourEnv)` returns the variables that point each tool at its file, for the files that exist; the library sets none of them — pass the ones you want with the command's environment:

| Variable | Tool | Notes |
| --- | --- | --- |
| `NPM_CONFIG_USERCONFIG` | npm | |
| `GIT_CONFIG_GLOBAL` | git 2.32+ | replaces both global files; left out when you set it yourself |
| `PIP_CONFIG_FILE` | pip | read in addition to pip's other files |
| `MAVEN_ARGS` (`-s <settings.xml> -Dsettings.security=<settings-security.xml>`) | Maven 3.9+ | no quotes, since `mvn` expands the variable unquoted; a path holding whitespace or a character the launchers treat specially is given by its 8.3 names, or, where no such name is free of them, the variable is withheld and `srt-win profile status` says why under `env_withheld`; older Maven needs `-s` on the command line |
| `RUSTUP_HOME` | rustup (`cargo`, `rustc`) | a directory: your `RUSTUP_HOME` if you set one, else `%USERPROFILE%\.rustup`; without it rustup's shims find no toolchain |
| `CARGO_HOME` | cargo | a directory: your `CARGO_HOME` if you set one, else `%USERPROFILE%\.cargo`; read-only — see below |
| — | NuGet | no variable names the user file: pass `--configfile`, or keep a `NuGet.Config` in or above the project |
| — | Gradle | no variable names `gradle.properties` (`GRADLE_USER_HOME` would move the caches too): pass properties as `ORG_GRADLE_PROJECT_<name>` or `-P` |

`RUSTUP_HOME` and `CARGO_HOME` are the two that name a directory rather than a file, and are returned only when the directory exists and the grant reaches it (a location outside your profile is not offered, and neither is the default in its place). With `CARGO_HOME` pointing at your real, read-only directory, cargo builds from what is already cached there (`--offline`) but cannot add to the registry cache or install binaries from inside the sandbox. That is the intended trade: an empty writable cache in the sandbox account's own profile would be no better, since cargo's downloads use the Windows TLS stack, which does not work under the sandbox token. `credentials` and `credentials.toml` in that directory stay unreadable — they are denied on the files themselves, whatever names the directory — so an operation that needs a registry token fails there. `config.toml` in it stays readable, like `.npmrc`: a registry token written there rather than in `credentials.toml` is readable to sandboxed commands.

**Stores you have moved.** The exclusion list protects each tool's store where the tool keeps it by default. If your own environment moves one to another place inside your profile, the grant protects what the variable names as well: `CARGO_HOME` (its `credentials` and `credentials.toml`), `GRADLE_USER_HOME` (its `enterprise\keys.properties` and `develocity\keys.properties`), `GNUPGHOME`, `DOCKER_CONFIG`, `AZURE_CONFIG_DIR`, `GH_CONFIG_DIR`, `AWS_SHARED_CREDENTIALS_FILE`, `AWS_CONFIG_FILE`, `NETRC`, and each file in `KUBECONFIG`. They are read from the environment `srt-win profile grant` runs in, recorded with the grant (`env_exclusions` in `srt-win profile status`), and never dropped by a later run — not when the variable changes or goes away, not with `--replace-excludes`: what was protected once stays protected until the grant is forgotten. A variable set after the grant was made takes effect at the next `srt-win profile grant`; until then a moved cargo home is not offered as `CARGO_HOME`, and `srt-win profile status` says so under `env_withheld`. Other variables that move a credential store are not followed; add such a place with `--exclude`.

#### Exclusions

There are two kinds.

**Protected paths** hold credentials, keys or tokens. They are never granted, and they are denied explicitly to the sandbox group (the deny is written before anything is granted; the commonest of these directories are created empty, to carry it, where they do not exist yet). A session cannot grant read access to one, to anything inside one, or to a directory above one — see [Restricting it](#restricting-it). They are:

- **Keys and sign-ins in the profile:** `.ssh`, `.gnupg`, `.aws`, `.azure`, `.kube`, `.docker`, `.terraform.d`, `.wrangler`, `.vercel`, `.netlify`, `.claude`, `.config\gcloud`, `.config\gh`, `.config\configstore`
- **The same tools' Windows locations:** `%APPDATA%\gcloud`, `GitHub CLI`, `gnupg`, `com.vercel.cli`, `netlify`, `xdg.config`, `terraform.d`, `terraform.rc`; `%LOCALAPPDATA%\heroku`
- **Token files and directories of further tools:** `%LOCALAPPDATA%\github-copilot`, `.config\github-copilot`, `.config\doctl`, `%APPDATA%\doctl`, `.config\op`, `.config\hub`, `.gem\credentials`, `.pulumi\credentials.json`, `%APPDATA%\postgresql\pgpass.conf`, `.pgpass`, `%APPDATA%\Composer\auth.json`, `.composer\auth.json`, `.fly\config.yml`, `.databrickscfg`, `.boto`, `.s3cfg`, `%APPDATA%\s3cmd.ini`, `.kaggle`, `.snowsql`, `.oci`, `.bluemix`, `.ibmcloud`, `.railway`, `.supabase` (where a tool installs itself beside its token file, as Pulumi and Fly do, only the file is excluded)
- **Feed sign-in caches:** `%LOCALAPPDATA%\.IdentityService`, `%LOCALAPPDATA%\MicrosoftCredentialProvider`
- **Credential files:** `.git-credentials`, `.netrc`, `_netrc`, `.pypirc`, `.vault-token`, `.terraformrc`, `.cargo\credentials`, `.cargo\credentials.toml`, `.config\git\credentials`, `.gradle\enterprise\keys.properties`, `.gradle\develocity\keys.properties`
- **Registry hives:** `NTUSER.DAT*`, `ntuser.ini`, `ntuser.pol`, `%LOCALAPPDATA%\Microsoft\Windows\UsrClass.dat*`
- **Browsers, mail and password managers:** the `User Data` directories of Chrome, Edge and Brave in every channel, Chromium, Vivaldi and Yandex Browser; Opera's directories; the profile directories of Firefox, SeaMonkey and Thunderbird; `EBWebView` directories under `%LOCALAPPDATA%\<app>` and `%LOCALAPPDATA%\Microsoft\<app>`; 1Password, Bitwarden, KeePass, KeePassXC
- **Windows' own stores,** under both `%APPDATA%\Microsoft` and `%LOCALAPPDATA%\Microsoft`: `Credentials`, `Protect`, `Vault`, `Crypto`, `SystemCertificates`; and `%LOCALAPPDATA%\Microsoft\IdentityCache`, `TokenBroker`, `OneAuth`, `Windows\INetCookies`, `Windows\INetCache`, `Windows\WebCache`
- **`%LOCALAPPDATA%\Packages`** (packaged applications' data) and this library's own state directory, `%LOCALAPPDATA%\sandbox-runtime` (its CA key is not in the profile: it is in `%ProgramData%\sandbox-runtime`)
- every other **file directly in the profile directory** except `.npmrc` and `.gitconfig`, and every **directory the list above does not name** (not denied, just not granted — see [What is readable](#what-is-readable))

**Left ungranted, but not closed:** `%LOCALAPPDATA%\Temp`. Every program you run drops files in the temporary directory, so nothing in it is readable through the grant — a file directly in it is as unreadable as before. But it is not a secret as a whole, and it is where sessions (and this library, for its trust bundle) stage directories of their own: it is not denied, and a session may grant a directory inside it with `filesystem.allowRead` or `allowWrite` as usual. Only a grant of the temporary directory itself, or of a directory above it, is refused, because that would cover everything in it. (The browser caches under `Microsoft\Windows` are protected, not merely ungranted: they hold cookie and history databases and pages fetched with your sign-ins, and nothing stages a session directory in them.)

**Links.** A junction or symbolic link is never granted through or written on. Where an excluded name is itself a link — `.ssh` or `.config` pointing into a `dotfiles` directory, say — the exclusion follows it: the link's target, if it is inside the profile, is excluded in its place (or becomes a directory of which only the right children are excluded), and is recorded with the grant at its real location. Links are resolved from the links themselves, one at a time, and only while they stay on this machine's drives; a link that leads to a network share is reported and not followed.

**Objects you may not change.** A real profile holds directories its user does not own (the Windows Installer cache, for one) and directories locked down so far that their own owner is denied reading. The grant works around them and says what it did — in its result, on the command line, and in `srt-win profile status` / `getWindowsProfileReadStatus()` — and none of them makes it fail or leaves it incomplete:

- **`notGranted`** — was to be made readable and its access list cannot be written. It stays unreadable to sandboxed commands; where it is a directory whose children are granted one by one, nothing beneath it is granted either.
- **`selfClosed`** — an exclusion whose deny cannot be written, and whose own access list gives the sandbox account no read: neither on the object itself nor, for a directory, in what it hands down to objects created or already inheriting beneath it. Closed without the deny. This is established for the directory and for what it hands down, not for every object already inside it — one of those may carry an allow of its own, and an excluded store is not walked.
- **`unverifiable`** — an exclusion whose deny cannot be written and which could not be examined, so nobody established whether the sandbox account is kept out. Each item says why (`cause`: the access list may not be read by you, the sandbox account is not known, the path is not on a local drive, or the look failed) and whether **you** can read its content (`callerReads`). One you can read without being able to see its access list is treated as readable to sandboxed commands — what admits you there is as a rule a group the sandbox account is in too — and is reported with the `unprotected` ones. For the others the warning states what is known (for instance that you cannot read them either) and promises nothing. A session starts either way; `getWindowsProfileReadWarnings()` returns `profile_exclusion_unverifiable` for them.
- **`staleAllow`** — a path that has left the grant (it was granted by an earlier run and is no longer part of it) and still carries the allow of that run, which could not be removed. It is readable through that entry; the warning is `profile_stale_allow`. It is not on the exclusion list. Nothing else is taken off an object that cannot be written — a deny that is still wanted is never touched.

**A protected path that is readable through an entry this product wrote** is the one case here that calls for action. It arises when a path carries an allow from an earlier run, is on the exclusion list now — the built-in list grew, or you added an exclusion — and its access list can no longer be written; or when a directory was granted whole, something beneath it became an exclusion, and the directory cannot be rewritten. It is reported among `unprotected` (the `profile_exclusion_unprotected` warning names these first), with `protectedExclusion: true` and `entry` on the item: `explicit` when the entry is on the object itself, `inherited` when it is a copy handed down from a directory above that could not be taken off the object. The session still starts — refusing every session over an object you cannot change would cost the sandbox and close nothing — and no per-command deny can help, since that would have to be written to the same access list. Where the entry is inherited the grant has already rewritten the directory it came from; what is left is the copy on the object. The item's `reason` gives the command that removes it, to be run as the object's owner or from an elevated prompt — `icacls "<path>" /remove:g "*<sandbox group SID>"` for an explicit entry, `icacls "<path>" /inheritance:e` for an inherited copy — followed by `srt-win profile grant` again. A `staleAllow` item carries the same two fields, with `protectedExclusion: false`.
- **`unprotected`** — an exclusion whose deny cannot be written and whose own access list lets the sandbox account read it. It was readable to that account before the grant, and would be without it: the sandbox account can open any path whose own access list admits it, whatever the directories above say, so leaving its parents ungranted would close nothing. The grant did not open it and cannot close it; its owner or an administrator can. A session on such a grant starts, and `SandboxManager.getWindowsProfileReadWarnings()` returns a `profile_exclusion_unprotected` warning naming the paths — show it.

The last three are what the access lists say when they are read, not what they said when the grant ran: `srt-win profile status` looks at each such exclusion again, so one that has been opened up since is reported as `unprotected` at the next session start, and one that can be denied by now is denied by the next run of the grant.

A grant reads as incomplete only when a run was cut short.

The list covers known stores. `AppData` holds the data of every application you run; an application's directory there is not readable unless the list of readable directories names it, or you add it — so an exclusion is needed only for a store that lies inside a readable directory.

#### When the grant changes

The grant is written, refreshed and removed only while no sandbox session or command of yours is running, so that **a session's view of your profile is fixed from its start to its end**. `grantWindowsProfileRead()` (`srt-win profile grant`), `srt-win profile forget` and uninstall write nothing and fail — `profile_grant_blocked_by_session`, `kept_grants_in_use` — while one is; close the running sessions and run it again. A write root kept from an earlier session that is, lies inside, or lies above an exclusion is forgotten by the grant, and named in its output and result (`forgottenRoots`): its inheriting allow would otherwise reach the excluded store, and a session that asks for such a root is refused anyway. That is the price of a refresh: a new item in a directory granted child by child becomes readable at the next refresh, and a refresh needs the sessions closed. While a grant or a forget runs (half a minute to many minutes on a large profile), a session or command that tries to start fails with `profile_operation_in_progress` — at once where it asks for the grant's status, after about three seconds where it waits for the lock — rather than waiting it out. Every session counts, whatever it was given: `initialize()` registers it with `srt-win`, and a command wrapped with no session behind it registers itself for as long as it runs (one more acquisition of `srt-win`'s lock per such command). A sandboxed command does not outlive its session: `srt-win exec` watches the process that started it, and if that process ends while the command runs — it is killed, or crashes — the command and everything it started are terminated at once and `srt-win exec` exits **26** (`session_ended` from `parseWindowsSandboxError`). So "no session is running" means no sandboxed process is. The refusals name the processes: `kept_grants_in_use` and `profile_grant_blocked_by_session` say for each whether it is a session or command, holds a session grant or deny, or runs on a kept write root.

#### Shared machines

The sandbox account and the sandbox group exist once per machine, not once per user. The read grant on your profile is a grant to that group. So once ANY user's profile is granted, sandboxed commands started by ANY local user who can use the sandbox can read the listed directories of that profile — not only commands you start. A person at another account on the same computer can read your per-user tools, the configuration files listed above and any directory you added with `--include` by running a sandboxed command.

On a computer that more than one person has an account on, do not apply the grant: install with `--skip-profile-grant` (`skipProfileGrant: true`), or run `srt-win profile forget` if it is already there. The sandbox works without it.

The same holds for the write grants kept on project roots (see [The child token and kept write grants](#the-child-token-and-kept-write-grants)): another user's sandboxed session can read a kept root, though not write it.

#### Restricting it

- **For a session:** `filesystem.denyRead` and `credentials.files` entries (`mode: "mask"` included — on Windows a masked file is unreadable) apply on top of the grant. They are the session's own: written for it on every granted path they cover — by `srt-win`, from its record, when it is handed the deny — and released when it ends; they are not recorded with the grant, and a read-denied file inside an `allowWrite` root is fine. `denyRead: ['~']` makes the whole profile unreadable for that session; the next session without it reads again. (Because `srt-win` does this and the library relies on it, a session refuses to start, with `srt_win_outdated`, on an `srt-win` that does not report the capabilities the library needs — whether or not a grant is recorded at that moment. The two can be different builds when a program embeds its own.)
- **For every session — persistent exclusions:** pass paths inside the profile (absolute, or relative to it) as `profileExclude` to the install, as `exclude` to `grantWindowsProfileRead()`, or as `srt-win profile grant --exclude <path>` (repeatable): for example the embedding program's own configuration directory. They are recorded with the grant and stay excluded on later runs that do not name them; `replaceExclusions: true` (`--replace-excludes`) makes the given list the whole added list. Nothing removes a built-in exclusion. These are lasting choices, for stores: a recorded exclusion is protected in every session, and no session can then use a directory above it as a write root. Do not record a session's own `denyRead` or `credentials.files` paths this way. If an earlier setup did (a project's `.env`, for instance) and a session is now refused its project directory, run the grant once more with the list you do want and `replaceExclusions: true`.
- **A session cannot grant its way to an exclusion.** `initialize()` rejects with `profile_exclusion_read_grant`, before granting anything, when a path the session would grant reaches an excluded one — compared with the exclusions recorded with the grant (built-in and added), after resolving links, junctions, short names and case; `srt-win acl grant` makes the same check itself:

  | The path is … | a protected path | the temporary directory |
  | --- | --- | --- |
  | the excluded path itself | refused | refused |
  | inside it | refused | allowed |
  | above it | refused | refused |

  This holds for `filesystem.allowRead` and for write roots (`allowWrite`, and so the working directory) alike: a write root grants read too, and its grant is kept between sessions. Above counts because a grant inherits: an excluded store created again beneath it would carry the grant. For the two wildcard entries (`EBWebView` under any directory of `%LOCALAPPDATA%` or `%LOCALAPPDATA%\Microsoft`) "above" means that such a directory exists beneath the path now: a tool's own directory there is grantable until one appears in it. A directory is checked for such stores when a session starts — every session, kept write roots included — not continuously; a path that exists and cannot be listed is refused like one that holds a store. So a session cannot use your profile directory, `AppData`, or another directory that contains an excluded path as its working directory — choose a narrower one, such as the project's own directory. An embedding program that means to open a protected store to its sessions for READING passes the path to `initialize()` itself — `SandboxManager.initialize(config, askCallback, false, { dangerouslyAllowReadOfProfileExclusions: [path] })`; this is not a configuration key. It admits an `allowRead` path that is a protected path or lies inside one. It never admits a write root, or any path above an exclusion. When no grant is recorded none of this applies: nothing in the profile is readable by default then.

#### Removing it

`forgetWindowsProfileRead({ srtWin })` or `srt-win profile forget` takes the sandbox group's entry off every recorded path, leaving each access list as it was, and removes the empty directories the grant created. `windows-uninstall` does the same. While a sandbox session or command is running nothing is removed and the call fails with `kept_grants_in_use`, naming the process. `forgetWindowsProfileReadAsync()` is the same removal without blocking the event loop. `srt-win profile status` shows what is recorded. After a removal sessions keep running; they no longer read the profile. A recorded path on a volume that cannot be reached, with nothing recorded that could find it when the volume returns, does not hold the removal open: it comes back in `deferred` (`srt-win profile forget --json`), is no longer recorded, and may still carry the entry if the volume returns.

A kept write grant on a volume that cannot be reached — a disk that is not attached, a drive with no media, a locked BitLocker volume, a share that does not answer — cannot be taken off, and does not have to be for `srt-win acl forget` to succeed: it is listed as pending and is removed — by the next session start, `forget` or uninstall — once the volume is back, wherever the directory has been moved to on it. For a volume that will not come back, `srt-win acl forget --drop-pending <path>` gives the record up and says what it leaves behind; nothing else drops one.

### TLS termination on Windows

`network.tlsTerminate` does not need the MITM CA in the sandbox user's certificate store. Only Schannel clients read that store, and they do not run inside the sandbox ([above](#the-child-token-and-kept-write-grants)); `windowsTrustCa()` / `srt-win user trust-ca` remain available but `initialize()` no longer checks for them.

Clients with their own TLS stack (msys2 `curl`, git on its OpenSSL backend, Node, Python) are covered by the env-var trust layer: the same trust bundle used on macOS/Linux is passed into the sandbox via `NODE_EXTRA_CA_CERTS`, `SSL_CERT_FILE`, `CURL_CA_BUNDLE`, `GIT_SSL_CAINFO`, `CARGO_HTTP_CAINFO`, etc., and the bundle path is added to the session's `allowRead` grant so the sandbox account can open it.

The MXC backend does not support `network.tlsTerminate`: `initialize()` refuses that combination.

### Windows-specific configuration

The cross-platform `filesystem` and `network` blocks apply as described above. Windows-only settings live under `windows`:

- `windows.backend` — `'mxc'` or `'srt-win'`. Defaults to `'srt-win'`. `initialize()` throws a `WindowsSandboxError` with code `backend_unsupported` when `'mxc'` cannot run the configuration on this host. Nothing falls back from one backend to the other, so the caller decides what to try next.
- `windows.proxyPortRange` — `[low, high]` inclusive port range the JS proxies bind inside. **Must match** the range passed to `windows-install --proxy-port-range` (default `[60080, 60089]`) — the WFP loopback PERMIT only covers that range.
- `windows.sublayerGuid` — WFP sublayer GUID under which the filters were installed. Omit to use the compile-time default; set only when enterprise tooling installed the filters under a custom sublayer.
- `windows.srtWin.path` — path to the `srt-win` binary. Omit to resolve the packaged `vendor/srt-win/<arch>/srt-win.exe`. Set when embedding `srt-win`'s CLI into a multicall binary; spawns then pass `--srt-win` as `argv[1]` so the embedder's dispatcher can route to `srt_win::run_from_args`.

### MXC backend (experimental)

`windows.backend: 'mxc'` runs commands in an MXC BaseContainer through the [`@microsoft/mxc-sdk`](https://www.npmjs.com/package/@microsoft/mxc-sdk) package (an optional peer dependency that needs Node 24 or later, so install it yourself, or pass your own SDK as `windowsMxcSdk` to `initialize()`). The OS applies the filesystem and network policy for each command, so there is no install step, no sandbox user and no ACL changes. It needs a Windows build with the BaseContainer tier; MXC's AppContainer tiers are never used. An embedder that bundles the SDK passes it to `initialize()` as the `windowsMxcSdk` option, an object with its `probe()` and `spawn()`; the package is then not resolved.

The SDK starts the process itself, so commands start with `spawnSandboxed()` rather than `wrapWithSandboxArgv()`, which throws under this backend:

```typescript
const proc = await SandboxManager.spawnSandboxed('npm test', { cwd })
proc.stdout?.pipe(process.stdout)
proc.stderr?.pipe(process.stderr)
const { exitCode, timedOut } = await proc.wait()
proc.dispose()
```

`spawnSandboxed()` takes the same `commandId` and `commandText` as `wrapWithSandboxArgv()`'s options, so per-command network lists and violation attribution work as on the other backends. `kill()` ends the command and everything it started. Each call checks its own policy with MXC's probe first and throws `backend_unsupported` if the host cannot enforce all of it; nothing falls back to a weaker policy or to srt-win.

What works: the network fence (only the proxy is reachable), reads everywhere on the system drive except the deny-list, writes only inside `allowWrite` and the host's temp folder (by its full path), per-command `allowRead`/`allowWrite`, credential masking of environment variables, and everyday tools such as cmd, PowerShell, git, node and whoami.

Known limitations:

- **MSYS2 programs do not start**: anything built on the MSYS2 runtime (`msys-2.0.dll`) crashes at startup with `0xC0000005` inside a BaseContainer, and Windows writes no crash record for it. That covers Git Bash (`bash.exe`, `sh.exe`), the Unix tools in Git for Windows' `usr\bin`, and git hooks or aliases that run through `sh`. Native `git.exe` works. Use cmd or PowerShell as the shell with this backend.
- **Sandboxed programs can open windows on the desktop.** UI is on for every command, because with it off any program that loads `user32` or `gdi32` (PowerShell, git, node and most other tools) fails at startup with `0xC0000142`. Clipboard access and input injection stay blocked.
- **Settings refused under mxc**, with `backend_unsupported`, because MXC cannot express them with the meaning they have elsewhere:
  - `network.tlsTerminate`, so credential masking of request headers is unavailable.
  - `filesystem.disabled` at the session level: MXC is allow-list in both directions, and the nearest request would restrict rather than lift restrictions. (Per command it keeps the session's policy, as on srt-win.)
  - `network.allowLocalBinding: true`, at the session level or per command: nothing outside the container can connect in.
- **Loopback with a proxy is closed by measurement, not by promise.** MXC 1.0 refuses a host proxy unless `ingress.default` is `allow`, and one without an app identity also needs host loopback allowed. On Windows 11 25H2 (build 26200.9711) that request still admitted no inbound connection, from loopback or the LAN, and blocked outbound connections to loopback ports other than the proxy's. MXC documents no guarantee of either.
- **`%TEMP%`, `%TMP%` and `%LOCALAPPDATA%` are per-command scratch.** MXC points them at a folder of its own for each command and deletes it when the command ends, so a file written there is not seen by the next command or on the host. Caches kept under `LOCALAPPDATA` (npm, pip and similar) do not persist between commands. The host's own temp folder is still writable by its full path.
- **The child's environment is sealed**: it gets a fixed set of Windows variables, the proxy settings and srt's own, never the user's profile environment.
- **Host file I/O can stall** for several seconds while several sandboxed commands run at once.
- **Bun** needs a build whose `fs` streams accept `windowsHandle`; Node 24 works.

### Local servers on Windows

By default a sandboxed command cannot connect to anything on `localhost` except the sandbox's own proxies: not a development server, not a database, not a server another sandboxed command started. `network.allowLocalBinding` — the same setting that opens local ports on macOS — opens loopback on Windows. It is off by default, and it is a property of the install:

```powershell
npx @anthropic-ai/sandbox-runtime windows-install --allow-loopback
```

```json
{ "network": { "allowLocalBinding": true } }
```

**What it opens.** Any service listening on the machine's loopback (`127.0.0.0/8` and `::1`, every TCP and UDP port) becomes reachable by sandboxed commands, whoever started it and whenever — including a local proxy or forwarder that carries traffic off the machine, which the domain allowlist does not cover. This is the same as on macOS with the setting on; Linux gives the sandbox its own loopback instead. Connections to any non-loopback address, the machine's own LAN address included, stay blocked. One loopback port, `1`, stays blocked as well, so that the sandbox can check its own fence.

**Set at install time, machine-wide.** The filters need an administrator, so the mode changes only by running `windows-install` again, elevated — with `--force`, as for any other change to an existing install (omit `--allow-loopback` to close loopback again). `srt-win status` reports it as `wfp.allow_loopback`, with a `loopback_notice` when it is open, and the fence probe and the dependency check say so in their warnings (`WINDOWS_ALLOW_LOOPBACK_EFFECT`).

**One mode per machine, not per session.** The key is written per session, but the mode it names belongs to the machine: every session on the machine, of every application that uses this install, must ask for the installed mode. A session that asks for the other one — in either direction — does not start: `initialize()` rejects with a `WindowsSandboxError` whose code is `wfp_loopback_mismatch`, `srt-win exec` exits 19 with the same code on its error line and launches nothing, and the dependency check reports it as an error when it is given the configuration, each naming the one install command to run. The mode cannot change for one command or through `updateConfig()`: those are refused the same way, and `reset()` then `initialize()` re-checks. Two applications that need different values therefore cannot share a machine; an embedder that offers the setting should say so where it offers it, and treat this error as "the machine is installed the other way", not as a broken install.

**Where the setting may come from.** Because it decides what sandboxed code can reach, an application embedding this library should take `network.allowLocalBinding` — and decide whether to install with `--allow-loopback` — only from a source the machine's user or administrator controls, never from a project's own files. The library cannot tell where its configuration came from; that is the embedder's duty.

**`no_proxy`.** With loopback closed the sandbox sets no `no_proxy`, so HTTP clients send `localhost` requests to the proxy like any other, where the domain allowlist decides them. With loopback open, the sandbox sets `no_proxy=localhost,127.0.0.1,::1` (in lower case only, like the other proxy variables) so that proxy-aware clients connect to local servers directly: those requests bypass the filtering proxy.

### Known limitations

- **Machines shared by several Windows users.** The sandbox account and group are one per machine, and a kept write grant names that group; `srt-win`'s refusal to run a command without the write-restricted token while kept grants exist is per Windows user. The library always uses that token, but another Windows user who runs `srt-win exec` directly without `--write-restricted-token`, or who runs an older release that does not use the token, can write into your kept project folders. `srt-win acl forget --all` removes the kept grants of the user who runs it.
- **Schannel-based clients do not work inside the sandbox** — see [The child token and kept write grants](#the-child-token-and-kept-write-grants) for the list.
- **Per-user tool installs are not reachable without the profile read grant** (see [Reading your user profile](#reading-your-user-profile)). Then the sandboxed process runs as `srt-sandbox`, not as you, so tools installed under your profile (nvm/fnm-managed Node, per-user `winget`/Scoop packages, `pip install --user`, `%LOCALAPPDATA%\Programs\…`) resolve on the inherited `PATH` but cannot be opened by the sandbox account. Prefer machine-wide installs (`Program Files`, `choco`/`winget --scope machine`), or add the specific profile paths to `filesystem.allowRead`.
- **Per-exec `filesystem.allowRead` / `filesystem.allowWrite` overrides are not supported.** Session-level `allowRead`/`allowWrite` (in the config passed to `initialize()`) work as described above; passing them per-command in `wrapWithSandbox`'s `customConfig` throws — grants are applied session-wide via `srt-win acl grant` at `initialize()`, and `srt-win exec` only exposes per-exec denies.
- **`proxyAuthToken` is visible in the runner's command line.** The proxy environment (including `http_proxy=http://srt:<token>@127.0.0.1:…`) is passed to the two-hop runner as `--env` arguments on `srt-win exec`'s argv, so the token is readable by any local principal that can open the runner process for `PROCESS_QUERY_LIMITED_INFORMATION`. The token exists so the sandboxed process can authenticate to the loopback proxy, so it is not a secret from the sandbox itself; on a single-user development machine this is generally acceptable, but on a shared host treat the proxy allowlist as reachable by other same-session principals.
- **Traffic carried by system services is not matched by the fence.** The WFP filters match connects made by processes running as `srt-sandbox`. File access over SMB (a `\\server\share` path, `net use`) is connected by the kernel's redirector rather than by the sandboxed process, and the logon-right denials on the sandbox account govern logons to this machine only. A sandboxed command has been observed to read and write a share on this machine's own SMB server, by loopback and by the machine's network address, with its own identity and with explicit credentials; whether a separate server accepts it is that server's decision. `wsl.exe` and the WSL service also answer a sandboxed process; nothing here establishes whether it can start a distribution, whose traffic would not leave as the sandbox account. Do not rely on `network.allowedDomains` / `deniedDomains` to cover SMB shares or WSL.
- **A sandboxed process that puts the anonymous token on a thread before creating a socket is not fenced.** The filtering engine attributes a connect to the token that was in effect when its socket was created, and the anonymous token (`ANONYMOUS LOGON`) is not the sandbox account. A sandboxed thread that impersonates it and then creates its socket can connect directly, without the proxies: to other machines and the internet, and to any listener on `127.0.0.0/8` or `::1`, not only the proxy port range — including local services that trust loopback callers. The only filter that could refuse this is one keyed on the anonymous token itself, which would apply to every process on the machine that uses that token, sandboxed or not; the filter set does not include one. Treat the network filter as stopping commands that connect directly, not code written to defeat it. `initialize()` probes the loopback destination each session and, where the connect goes through, reports it as the `anonymous-loopback` residual on the result of `verifyWindowsWfpEgress()` and as a warning in the debug log — it does not fail the session. The off-machine probe (`anonymous-egress`) cannot change the result and can take seconds, so it runs only when asked for: `verifyWindowsWfpEgress({ anonymousEgress: true })`, or `srt-win wfp verify --anonymous-egress`.
- **A token derived from the sandboxed process's own token is not fenced either.** The sandbox-account BLOCK matches a token that is granted the match right through an allow entry for the account's SID. A sandboxed process can derive a copy of its own token that no such entry matches (`CreateRestrictedToken`): one whose user SID is deny-only — an allow entry never matches a deny-only SID — or one whose restricting-SID list no longer contains the account's SID, so the second pass a restricted token needs is not satisfied. If it impersonates that copy and connects on a socket created under it, the BLOCK does not match and the connect is not fenced at all — off-machine and loopback destinations alike. This holds under the write-restricted token every sandboxed command runs with. No change to the filter descriptors closes it; it needs the policy inverted (block by default, permit what is named), which would apply to every account on the machine. `initialize()` probes the deny-only variant each session and, where the connect goes through, reports it as the `deny-only-user-sid` residual on the result of `verifyWindowsWfpEgress()` and as a warning in the debug log — it does not fail the session.
- **DNS resolution via the system resolver is not fenced.** `getaddrinfo()` is serviced by the `Dnscache` service running as `NETWORK SERVICE`, so name resolution succeeds even though the subsequent `connect()` from the sandboxed process is blocked. Tools that do their own UDP/53 (`nslookup`, `dig`) are fenced. This mirrors the macOS behaviour.

### Uninstall

```powershell
npx @anthropic-ai/sandbox-runtime windows-uninstall
```

Removes the WFP filter set, the `srt-sandbox` account and its profile, the `sandbox-runtime-users` group, the write grants kept on `allowWrite` roots by sessions of the user running it, that user's profile read grant, and removes the `HKLM\SOFTWARE\sandbox-runtime` key (credential, marker, CA record) — one UAC prompt. It refuses up front, with `kept_grants_in_use`, while a sandbox session or command of yours is running. That is checked once, before the prompt: a session started between the check and the elevated step is not kept out, loses its account under it, and is named when the uninstall finishes. Nothing is removed before the prompt is accepted: declining it leaves the sandbox and every grant as they were. The elevated step removes the install; the grants are then taken off by the process that asked, as the user who asked, whenever the account is gone. If one cannot be, the uninstall says which, exits non-zero, and `srt-win acl forget --all` / `srt-win profile forget` finish it later — also after a reinstall, which gives the group a new identifier: the old one is remembered with the grants. A grant on a disk that is not attached is listed rather than reported as removed. `%ProgramData%\sandbox-runtime` (the CA key material) is left in place; delete it (and `%LOCALAPPDATA%\sandbox-runtime` per user) manually for a full sweep.

## Development

```bash
# Install dependencies
npm install

# Build the project
npm run build

# Run tests
npm test

# Type checking
npm run typecheck

# Lint code
npm run lint

# Format code
npm run format
```

### Building Seccomp Binaries

The BPF filter and `apply-seccomp` loader are compiled from C source in `vendor/seccomp-src/` via `npm run build:seccomp` (Linux only; needs `gcc` and `libseccomp-dev`). CI runs it before tests on each Linux arch, and the release workflow builds both arches and bundles them into the published package.

## Implementation Details

### Network Isolation Architecture

The sandbox runs HTTP and SOCKS5 proxy servers on the host machine that filter all network requests based on permission rules:

1. **HTTP/HTTPS Traffic**: An HTTP proxy server intercepts requests and validates them against allowed/denied domains
2. **Other Network Traffic**: A SOCKS5 proxy handles all other TCP connections (SSH, database connections, etc.)
3. **Permission Enforcement**: The proxies enforce the `permissions` rules from your configuration

**Platform-specific proxy communication:**

- **Linux**: Requests are routed via the filesystem over Unix domain sockets (using `socat` for bridging). The network namespace is removed from the bubblewrap container, ensuring all network traffic must go through the proxies.

- **macOS**: The Seatbelt profile allows communication only to specific localhost ports where the proxies listen. All other network access is blocked.

- **Windows**: WFP `ALE_AUTH_CONNECT` filters block outbound connects made by a process running as the `srt-sandbox` account except loopback to the configured proxy port range (a sandboxed process that puts the anonymous token, or another token derived from its own, on a thread before creating a socket is not fenced, and neither is traffic a system service carries for it — see the Windows [Known limitations](#known-limitations)). The proxies bind inside that range. Environment variables (`HTTP_PROXY`, `HTTPS_PROXY`, `ALL_PROXY`, …) point tools at the proxies, but the WFP filter is the boundary — a process that ignores or unsets them is still fenced. Each proxy variable is in the sandboxed command's environment under one name only (two spellings of one name break every process start made through .NET): `http_proxy`, `https_proxy`, `ftp_proxy`, `all_proxy`, `no_proxy` and `grpc_proxy` in lower case and `RSYNC_PROXY` in upper case, the spellings the case-sensitive Cygwin/MSYS2 tools read. Native Windows programs look names up ignoring case and find them under either spelling. A case-sensitive reader of the upper-case name does not: in Git Bash `$HTTPS_PROXY` expands to nothing (`$https_proxy` has the value), and code that reads the upper-case key from a copy of the environment (`{...process.env}.HTTPS_PROXY` in Node) gets `undefined`. Any other `*_PROXY` variable keeps the one spelling it arrives with.

**git over SSH (macOS/Linux):** `ssh` reads no proxy variable, so srt sets `GIT_SSH_COMMAND` to an `ssh` whose `ProxyCommand` opens an HTTP CONNECT through the proxy and presents its token: `socat` on Linux, and on macOS a `/bin/sh` script around `/usr/bin/nc`, carried in `SRT_SSH_PROXY_COMMAND`, which keeps the token out of the arguments of `ssh` and of what it starts. (On macOS, a `socksProxyPort` or `httpProxyPort` of your own keeps `nc -X 5` to the SOCKS port.) The destination is held to `allowedDomains` / `deniedDomains` like any other: `github.com` admits port 22, `github.com:443` does not. On macOS a refusal is one line on stderr before ssh's own, with the proxy's reason: `sandbox proxy: github.com:22: 403 host is not on the allow list`. On Linux it is up to `socat`: 1.8.1 prints the reason, 1.8.0 nothing. What ssh needs to authenticate is a separate matter: its agent's socket has to be in `allowUnixSockets`, and its keys readable. An `ssh` that git does not start is not covered.

**Node.js (Windows):** Node's built-in `fetch`, `http` and `https` clients read `HTTP_PROXY`/`HTTPS_PROXY` only when asked to, so on Windows srt sets `NODE_USE_ENV_PROXY=1` alongside them (read by Node 22.21+ and 24.5+; on older releases those clients still connect directly and are refused). The two do not use the proxy the same way: `http.get` to an `http://` URL sends the request to the proxy, while `fetch` opens a CONNECT tunnel even for an `http://` URL, so for `fetch` the proxy sees and filters the host and port and nothing of the request inside the tunnel. With the variable set, Node's default agent proxies every request, so a library that already does its own proxying through that agent (it is handed the proxy's address and sends its requests there) has those requests proxied a second time and fails. To opt out, clear the variable in the command (in `cmd`, `set "NODE_USE_ENV_PROXY=" & set "node_use_env_proxy=" & node app.js`: a `*_PROXY` name is in the environment in both cases, and `set` removes one entry at a time), or give it a value of your own in the environment variables you pass for the sandboxed command: a caller's value replaces the generated one. On macOS and Linux srt does not set it.

**JVM tools (macOS/Linux):** the JVM ignores `HTTPS_PROXY`/`NO_PROXY` and has no environment variable for proxy credentials — proxy selection comes from the `https.proxyHost` system properties and the credential can only be supplied through `java.net.Authenticator`. So JVM-based tools (Bazel's gRPC remote cache, Gradle, Maven, …) would otherwise dial the target directly and fail, or reach the proxy without its token and get a 407. To close that gap srt injects a small `-javaagent` via `JAVA_TOOL_OPTIONS` (the env var carries only the jar path, the credential stays in `HTTPS_PROXY`). At JVM start the agent sets `http[s].proxyHost`/`Port` and `http.nonProxyHosts` from the proxy env vars, re-enables Basic auth for CONNECT tunnels, and installs an Authenticator for the proxy endpoint. Explicit `-D` proxy properties on the JVM command line still win, and any inherited `JAVA_TOOL_OPTIONS` is preserved (unless it is a denied credential env var). Every JVM prints a `Picked up JAVA_TOOL_OPTIONS: …` line to stderr as a result; a jlink'd runtime built without the `java.instrument` module cannot load agents and will refuse to start under the sandbox — unset `JAVA_TOOL_OPTIONS` in the command for such a tool. The jar ships in the npm package as `vendor/java-proxy-agent/srt-proxy-agent.jar` (source: `vendor/java-proxy-agent-src/`; built by the release workflow, or locally with `npm run build:java-agent` — needs a JDK ≥ 17). If it is not found, `JAVA_TOOL_OPTIONS` is left alone and JVMs behave as before; bundlers can point at their own copy with `javaAgentJarPath`.

### TLS Termination

With `network.tlsTerminate`, a CONNECT to an allowed host that is not in `excludeDomains` is answered `200`, and the client's first bytes are read. If they are a TLS ClientHello, the TLS is terminated in the SRT process, on the tunnel's own socket: the leaf certificate is minted for the server name read from the ClientHello (for the CONNECT target when there is none, and always with `requireHostMatch`), and the decrypted connection is handed to an HTTP server that never listens. Each request on it goes through `filterRequest` and the credential hooks and is forwarded upstream over a separate, certificate-verified TLS connection. The decrypted traffic, and the credentials injected into it, stay inside the SRT process and leave it only re-encrypted, to that verified upstream. Nothing is opened that another process could connect to: there is no per-tunnel listener and no per-tunnel socket file. A CONNECT whose first bytes are not TLS is tunnelled opaquely, as before (or refused, with `refuseOpaqueTunnels`).

**Runtime requirement.** Handing a decrypted connection to an HTTP server needs an `http.Server` that serves a connection passed to it with `emit('connection')`. Node's does, and Bun's does from 1.4. On an older Bun, `SandboxManager.initialize` with `network.tlsTerminate` set throws before it starts anything, with an error that names the runtime found:

```
tlsTerminate needs Node, or Bun 1.4 or later (this is Bun 1.3.13)
```

A program built with `bun build --compile` runs on the Bun that built it, so build it with Bun 1.4 or later. Without `tlsTerminate`, nothing changes on any runtime. Should a tunnel still reach the proxy on such a runtime, it is closed rather than left hanging.

**Limits.** At most `maxTunnels` tunnels (default 256) are terminated at once, and each must finish its handshake within `handshakeTimeoutMs` (default 10 s) of its CONNECT; see [Network Configuration](#network-configuration). Past its handshake, an idle tunnel (no request on it, nothing queued for its client) is closed and its slot freed: 10 s after its ClientHello if no whole request head has come, and 6 s after a response if none has followed, which is 1 s later than the `Keep-Alive: timeout=5` that responses carry; a client that does not answer the close is cut off as long again later. A tunnel whose request is not all in or is held back for an upstream that takes no more of it, or whose client does not take what is queued for it, is closed 300 to 360 s after anything last moved. A client that goes on reading, slowly or in bursts, loses nothing; that it reads shows as the kernel's send buffer frees up, up to a megabyte or two at a time, so one that takes less than about 5 KB/s of a response larger than the kernel's buffers hold counts as one that has stopped. A whole request may wait for its response without limit. Leaf certificates share one key per CA, and the proxy keeps those of the 256 most recently used host names.

**Memory held for slow peers.** A response to a client that is not reading waits once about 1 MiB is queued for that client, or once all tunnels together have 256 MiB queued, on Node and Bun alike. A request body to an upstream that is not reading is held back by the runtime under Node. Under Bun, the proxy does it itself (it pauses a tunnel once 4 MiB of its request body is buffered, or once the shared 256 MiB is used), but that only works on a connection the proxy is handed by its host. The proxy `SandboxManager` runs accepts its own connections, and Bun keeps reading such a tunnel while it is paused. So under Bun an upload to an upstream that has stopped reading is buffered in the SRT process without bound. This is a limitation of the runtime. Use Node where a sandboxed process may upload more than the host can hold.

**Changes a `tlsTerminate` user can observe.** On a supported runtime, compared with the per-tunnel listener:

- The tunnel cap: past `maxTunnels`, a CONNECT is answered `503` (`X-Proxy-Error: too-many-tunnels`), whether or not it would have carried TLS.
- The handshake deadline: a tunnel that has not finished its TLS handshake within `handshakeTimeoutMs` of its CONNECT is closed.
- Idle tunnels are closed 6 s after a response, as before, and 10 s after a ClientHello that no request follows (before: about 12 s under Bun, 90 s under Node). An upload is cut once it has not moved for 300 to 360 s, no longer 300 s after it began; so is a response of which the client takes nothing (before: never).
- The server name passed to `filterRequest` (`sni`) is lower-cased.
- With `requireHostMatch`, the leaf certificate is always the CONNECT target's, whatever server name the client asks for (a name that does not match gets `421`, as before).
- A ClientHello whose server name cannot be read as a plain DNS name (letters, digits and inner hyphens in dot-separated labels, with no trailing dot; for example one with an underscore) gets the CONNECT target's leaf certificate instead of one minted for that name. With `requireHostMatch`, its requests are answered `421`.
- Under Bun, an HTTP/1.1 request without a `Host` header inside a tunnel is answered `400`, as Node's parser already does.

### Filesystem Isolation

Filesystem restrictions are enforced at the OS level:

- **macOS**: Uses `sandbox-exec` with dynamically generated Seatbelt profiles that specify allowed read/write paths
- **Linux**: Uses `bubblewrap` with bind mounts, marking directories as read-only or read-write based on configuration
- **Windows**: Writes additive `(OI)(CI)` explicit ACEs for the `srt-sandbox` SID onto the configured paths (ALLOW on `allowRead`/`allowWrite`, DENY on `denyRead`/`denyWrite`), then removes them at `reset()`

**Default filesystem permissions:**

- **Read** (deny-then-allow): Allowed everywhere by default. You can deny broad regions, then re-allow specific paths within them. `allowRead` takes precedence over `denyRead`.

  - Example: `denyRead: ["~/.ssh"]` to block access to SSH keys
  - Example: `denyRead: ["/Users"], allowRead: ["."]` to block all of `/Users` except the workspace
  - Empty `denyRead: []` = full read access (nothing denied)

- **Write** (allow-only): Denied everywhere by default. You must explicitly allow paths.
  - Example: `allowWrite: [".", "/tmp"]` to allow writes to current directory and /tmp
  - Empty `allowWrite: []` = no write access (nothing allowed)
  - `denyWrite` creates exceptions within allowed paths (deny takes precedence)

**Precedence is intentionally opposite for reads vs writes:** `allowRead` overrides `denyRead`, while `denyWrite` overrides `allowWrite`. This lets you carve out readable regions within denied areas, and carve out protected regions within writable areas. On Linux and Windows that also holds when the `denyWrite` entry is at or above the `allowWrite` one — `allowWrite: ["/", "/work"]` with `denyWrite: ["/"]` leaves `/work` read-only rather than writable — and with debug logging on (`SRT_DEBUG`) a warning names both paths.

**Writes through links (Linux and macOS):** a write is judged by where it lands, after symbolic links are followed. A link inside an allowed write path that leads out of it gives a command nothing: the write is refused. A link that leads into an allowed write path works like any other name for that place. A hard link is a second name for the file itself: on Linux a file outside the allowed write paths that already has a hard link inside one can be written through it, and a sandboxed command cannot create such a link. On macOS nothing is promised for such a file.

**Read-side rules (Linux):** an entry is matched by the name it is, not by what it points at.

- An `allowRead` entry re-allows the name it names, so a link planted at an allowed path cannot re-open a denied one. One that is itself a symlink is bound back at its own name, from the target it was checked against: the target's own path stays hidden, and the target's contents are reachable only through the name. A `denyRead` entry or a credential mask that overlaps that target — at it, inside it, or covering it — wins over the carve-out, which is then not restored at all: the name is absent inside the sandbox rather than serving what the deny hides. The denied directory the carve-out is being restored into is not such an overlap, nor is anything above it: those are what the carve-out is an exception to. Neither is an entry that denies nothing — one naming a path that is not there, or a file an `allowRead` entry lifts.
- A `denyRead` of `/` together with an `allowRead` of `/` denies nothing: the root deny is expanded into the root's children, and the allow covers every one of them.
- A `denyRead` entry naming a FILE is lifted only by an `allowRead` entry naming that same file. An `allowRead` entry that is a symlink to it names the link, so it does not cancel the deny of its target.
- A `denyRead` entry that cannot be inspected (a parent made unsearchable, a dead network mount) hides the deepest directory above it that can be — never `/`, so when `/` is the only one left the entry mounts nothing and that deny is not enforced (the wrap logs which entry, and why, under `SRT_DEBUG`). Such a stand-in hides more than was written: nothing beneath it is readable, carve-outs named there included, and a carve-out elsewhere that resolves beneath it is not restored either.

**Write denies on paths that do not exist yet (Linux):** bubblewrap can only deny a path by mounting over it, so for a `denyWrite` path that is absent under a writable directory it first creates a mount point there: an empty, read-only file (or an empty directory for a missing intermediate component) that is visible on the host for as long as a sandbox is alive and is removed afterwards. Host tools therefore see such a path as existing while a sandboxed command runs, which matters for paths whose existence is their meaning (a lockfile such as `.git/config.lock` makes `git config` report "could not lock config file"). A process that dies without an exit event (`SIGKILL`, OOM) cannot remove its mount points, and nothing removes them later: they cannot be told from an empty file or directory of your own, or from the mount points of another process's sandbox that is still running. A later command finds a path that exists, binds it read-only like any other, and leaves it on the host until you remove it. Where a file lies above the path (`denyWrite: ["f/x"]`, and `f` is a file), no mount point can be made below it: the file itself is bound read-only, which keeps it there.

- No mount point is made where none can be: in a directory that refuses this user, when the refusal is not this user's to lift (another user's directory it may not write, a read-only file system, an immutable directory). bubblewrap could not create the path there, and would stop every command from starting; the sandboxed command cannot create it either, so the deny holds without a mount. The directories above the path are kept from being moved aside as for any other deny. A directory of your own that only its mode closes keeps its mount point, because the command could open it with `chmod`. Should somebody else lift the refusal while a command runs (the owner, an administrator, a remount), that command can create the path; the next one gets its mount point.
- On a Windows drive under WSL 2 (`/mnt/c`, a 9p mount) the Windows ACL decides what can be created, and Linux is told nothing of it: every folder looks like yours and writable. The only way to know is to try, so there, and only there, the library makes the mount point itself while it wraps the command, instead of leaving it to bubblewrap when the command runs: the same empty file or directory, at the same path, removed by the same clean-up. It is on the drive from the wrap on, also for a command that is never run, until `cleanupAfterCommand()` or `reset()`. A file deny in a folder that takes subfolders but no files (`C:\`) is covered by an empty directory. If nothing can be made and the folder refuses even to be given the mode it has, no mount point is made, as above.

**Note (Linux, large profiles):** The wrapped string runs as one argument of `sh -c`, which Linux caps at 32 pages (128 KiB with 4 KiB pages). A profile that would not fit, with 4 KiB to spare for a prefix of the caller's own, has its mounts written to an unnamed file (`O_TMPFILE`) that the wrapping process holds open and bubblewrap reads through `--args`. The string then reads `/bin/sh -c '…' srt-args /proc/<wrapping pid>/fd/<n> bwrap … --args 9 …`: still a simple command, which opens the profile on fd 9 and runs bubblewrap. The environment and the command stay on the command line; the file holds mount paths only.

- The profile is never given a name, so nothing can be put in its place between the wrap and the execution — not a command the process sandboxed, not a sandbox another process of the same user started with tmpdir writable, not a rename of a directory above `TMPDIR`. Every sandbox this library starts has its own PID namespace and a fresh `/proc`, so none of them can reach `/proc/<wrapping pid>` either.
- Not covered: another process of the same user running outside a sandbox can read a pending profile through `/proc`. It can already read the wrapping process's memory, so this gives it nothing new.
- The string must be run while the process that produced it is alive, and before the runtime cleans up after that command (`cleanupAfterCommand()`), which is when the profile is released.
- The profile needs a directory that takes an `O_TMPFILE` file — `os.tmpdir()`, else `/dev/shm` — and a readable `/proc/self/fd`. Without them an over-long profile is refused at wrap time with the reason; there is no fallback to a named file. Profiles that fit the command line do not use any of this.
- bubblewrap parses at most 9000 arguments (about 3000 mounts). A profile past that, or a command too long for one argument by itself, fails at wrap time with an error. The [mandatory deny paths](#mandatory-deny-paths-auto-protected-files) count too, and no list in the configuration holds them: a git repository directly inside a writable working directory takes four mounts (its hooks, its config, and the two directories above them), so some 730 repositories reach the limit by themselves. The error says how many of the arguments are theirs. There are fewer when the command runs from a directory with fewer repositories in it, or when `allowWrite` names fewer of them; a lower `mandatoryDenySearchDepth` leaves the deeper ones unprotected.
- Every one of these wrap-time refusals is a `LinuxSandboxProfileError`, exported from the package root, with a `LinuxSandboxProfileErrorCode` on `.code` to tell the cases apart; branch on `.code` rather than on the message. They say the configuration expands to a profile this host cannot run, except `command_too_long` and `nul_in_path`, which also fire on what the embedding program passed in. A wrap that threw has already released what it held: do not call `cleanupAfterCommand()` for it, or a sandbox still running loses its mount points.

### Mandatory Deny Paths (Auto-Protected Files)

Certain sensitive files and directories are **always blocked from writes**, even if they fall within an allowed write path. This provides defense-in-depth against sandbox escapes and configuration tampering.

**Always-blocked files:**

- Shell config files: `.bashrc`, `.bash_profile`, `.zshrc`, `.zprofile`, `.profile`
- Git config files: `.gitconfig`, `.gitmodules`
- Other sensitive files: `.ripgreprc`, `.mcp.json`

**Always-blocked directories:**

- IDE directories: `.vscode/`, `.idea/`
- Claude config directories: `.claude/commands/`, `.claude/agents/`
- Git hooks and config: `.git/hooks/`, `.git/config`. Where the working directory is a worktree or a submodule, its `.git` is a file: on Linux that file is blocked, so it can be read but not changed, moved or removed.

These paths are blocked automatically - you don't need to add them to `denyWrite`. For example, even with `allowWrite: ["."]`, writing to `.bashrc` or `.git/hooks/pre-commit` will fail:

```bash
$ srt 'echo "malicious" >> .bashrc'
/bin/bash: .bashrc: Operation not permitted

$ srt 'echo "bad" > .git/hooks/pre-commit'
/bin/bash: .git/hooks/pre-commit: Operation not permitted
```

**Note (Linux):** A mandatory deny path that does not exist yet is blocked as well. bubblewrap covers it with a read-only `/dev/null`, or mounts an empty read-only directory at the first missing intermediate component, and those host mount points are removed by `cleanupAfterCommand()` — see "Write denies on paths that do not exist yet (Linux)" above. macOS uses glob patterns, which cover existing and new files alike.

**Pinned directories (Linux):** Every existing ancestor of a protected path (a write-denied path, a read-denied file or directory, a masked credential file) up to the allowed write root covering it is made a mountpoint — "pinned" — and cannot be renamed or removed from inside the sandbox: `mv` or `rmdir` of such a directory (for example a nested repository's parent) fails with `EBUSY` ("Device or resource busy"), and `rm -rf` of a nested repository leaves the pinned directories and the protected files behind (as with `.git/hooks`). A pin is buried under the mounts above it, so it never appears on a lookup path: reads, writes, creation, renames and hard links inside or across a pinned directory are unaffected.

With `allowWrite: ["/"]` the pins reach every ancestor, including any other allowed write root that is one (`mv /work /work.bak` fails with `EBUSY` given `allowWrite: ["/", "/work"]` and a protected path inside `/work`). They stop below the top-level directory, which is bound writable over them, and that directory is the one new filesystem boundary: `mv` or `ln` between two top-level directories — say `/tmp` and `/home` — fails with `EXDEV` ("Invalid cross-device link"), as it does on any host where they are separate filesystems. `mv` falls back to a copy; `ln` and a raw `rename(2)` do not.

A wrap that carries no write restrictions at all — `filesystem.disabled` with credential masks still in force, or a library caller passing no write config while a `denyRead` entry or a mask still seeds a pin — is the same shape: the whole tree is bound writable, so it gets the same pins and the same top-level covers, and the same `EXDEV` boundary applies there too.

**Linux search depth:** On Linux, the sandbox uses `ripgrep` to scan for dangerous files in subdirectories within allowed write paths. By default, it searches up to 3 levels deep for performance: a dangerous file is found down to `a/b/.bashrc`, and a dangerous directory, or the hooks and config of a repository, one level higher up (`a/.vscode`, `a/.claude/commands`, `a/.git/hooks`). Ignore files (`.gitignore`, `.ignore`) do not hide anything from it, and a directory of the user's own that it cannot read is denied whole. A dangerous directory other than a repository's hooks is only seen if it holds a file directly: below the working directory, one that is empty or does not exist yet can be filled. A repository that has no `hooks` directory has an empty file in its place while a command runs, which stops `git init` from being run again there and a hook from being installed. You can configure this with `mandatoryDenySearchDepth`:

```json
{
  "mandatoryDenySearchDepth": 5,
  "filesystem": {
    "allowWrite": ["."]
  }
}
```

- Default: `3` (searches up to 3 levels deep)
- Range: `1` to `10`
- Higher values provide more protection but slower performance
- Files in CWD (depth 0) are always protected regardless of this setting

### Unix Socket Restrictions (Linux)

On Linux, the sandbox uses **seccomp BPF (Berkeley Packet Filter)** to block Unix domain socket creation at the syscall level. This provides an additional layer of security to prevent processes from creating new Unix domain sockets for local IPC (unless explicitly allowed).

**How it works:**

1. **Baked-in BPF filter**: The package ships a static `apply-seccomp` binary for x64 and arm64 with the seccomp BPF filter compiled in. The filter is architecture-specific but libc-independent, so the binary works with both glibc and musl.

2. **Runtime detection**: The sandbox automatically detects your system's architecture and uses the matching `apply-seccomp` binary.

3. **Syscall filtering**: The BPF filter intercepts the `socket()` syscall and blocks creation of `AF_UNIX` sockets by returning `EPERM`. This prevents sandboxed code from creating new Unix domain sockets.

4. **Two-stage application using apply-seccomp binary**:
   - Outer bwrap creates the sandbox with filesystem, network, and PID namespace restrictions
   - Network bridging processes (socat) start inside the sandbox (need Unix sockets), and the wrapper waits until both listen
   - apply-seccomp creates a nested user+PID+mount namespace and remounts `/proc`
   - Inside the nested namespace, apply-seccomp acts as PID 1 (non-dumpable init/reaper)
   - apply-seccomp forks, applies the seccomp filter via `prctl()`, and execs the user command
   - User command runs with all sandbox restrictions plus Unix socket creation blocking

**PID namespace isolation**: The nested PID namespace ensures the user command cannot see or address any process that runs without the seccomp filter (bwrap's init, the shell wrapper, or the socat helpers). This keeps the seccomp boundary intact regardless of `kernel.yama.ptrace_scope`, since unfiltered helpers are not reachable via `ptrace` or `/proc/N/mem`. The inner PID 1 sets `PR_SET_DUMPABLE=0` so it is not ptraceable either. If nested namespace creation fails, apply-seccomp aborts rather than running without isolation.

**Security limitations**: The filter blocks `socket(AF_UNIX, ...)` and the `io_uring_setup`/`io_uring_enter`/`io_uring_register` syscalls (the latter three because `IORING_OP_SOCKET` on Linux 5.19+ would otherwise bypass the `socket()` rule). It does not prevent operations on Unix socket file descriptors inherited from parent processes or passed via `SCM_RIGHTS`. For most sandboxing scenarios, blocking socket creation is sufficient to prevent unauthorized IPC.

**Zero runtime dependencies**: Pre-built static apply-seccomp binaries and pre-generated BPF filters are included for x64 and arm64 architectures. No compilation tools or external dependencies required at runtime.

**Architecture support**: x64 and arm64 are fully supported with pre-built binaries. Other architectures are not currently supported. To use sandboxing without Unix socket blocking on unsupported architectures, set `allowAllUnixSockets: true` in your configuration.

### Violation Detection and Monitoring

When a sandboxed process attempts to access a restricted resource:

1. **Blocks the operation** at the OS level (returns `EPERM` error)
2. **Logs the violation** (platform-specific mechanisms)
3. **Notifies the user** (in Claude Code, this triggers a permission prompt)

**macOS**: The sandbox runtime taps into macOS's system sandbox violation log store. This provides real-time notifications with detailed information about what was attempted and why it was blocked. This is the same mechanism Claude Code uses for violation detection.

```bash
# View sandbox violations in real-time
log stream --predicate 'process == "sandbox-exec"' --style syslog
```

**Linux**: Bubblewrap doesn't provide built-in violation reporting. Use `strace` to trace system calls and identify blocked operations:

```bash
# Trace all denied operations
strace -f srt <your-command> 2>&1 | grep EPERM

# Trace specific file operations
strace -f -e trace=open,openat,stat,access srt <your-command> 2>&1 | grep EPERM

# Trace network operations
strace -f -e trace=network srt <your-command> 2>&1 | grep EPERM
```

### Advanced: Bring Your Own Proxy

For more sophisticated network filtering, you can configure the sandbox to use your own proxy instead of the built-in ones. This enables:

- **Traffic inspection**: Use tools like [mitmproxy](https://mitmproxy.org/) to inspect and modify traffic
- **Custom filtering logic**: Implement complex rules beyond simple domain allowlists
- **Audit logging**: Log all network requests for compliance or debugging

**Example with mitmproxy:**

```bash
# Start mitmproxy with custom filtering script
mitmproxy -s custom_filter.py --listen-port 8888
```

Note: Custom proxy configuration is not yet supported in the new configuration format. This feature will be added in a future release.

**Important security consideration:** Even with domain allowlists, exfiltration vectors may exist. For example, allowing `github.com` lets a process push to any repository. With a custom MITM proxy and proper certificate setup, you can inspect and filter specific API calls to prevent this.

### Security Limitations

- Network Sandboxing Limitations: The network filtering system operates by restricting the domains that processes are allowed to connect to. It does not otherwise inspect the traffic passing through the proxy and users are responsible for ensuring they only allow trusted domains in their policy. Allowed hostnames are additionally checked against a denied set of resolved addresses before a direct dial (see **Resolved-address check** above), so a permitted name cannot be pointed at loopback, link-local, this host's own addresses or an IP you listed in `deniedDomains`; other private ranges are only covered if you list them in `deniedResolvedAddresses` (a wildcard entry on a domain whose DNS you do not control can otherwise be aimed at services on your LAN), and connections that leave through `parentProxy`/`mitmProxy` rely on that hop for the equivalent check.

<Warning>
Users should be aware of potential risks that come from allowing broad domains like `github.com` that may allow for data exfiltration. Also, in some cases it may be possible to bypass the network filtering through [domain fronting](https://en.wikipedia.org/wiki/Domain_fronting).
</Warning>

- Privilege Escalation via Unix Sockets: The `allowUnixSockets` configuration can inadvertently grant access to powerful system services that could lead to sandbox bypasses. For example, if it is used to allow access to `/var/run/docker.sock` this would effectively grant access to the host system through exploiting the docker socket. Users are encouraged to carefully consider any unix sockets that they allow through the sandbox.
- Filesystem Permission Escalation: Overly broad filesystem write permissions can enable privilege escalation attacks. Allowing writes to directories containing executables in `$PATH`, system configuration directories, or user shell configuration files (`.bashrc`, `.zshrc`) can lead to code execution in different security contexts when other users or system processes access these files.
- Where This Package Is Installed: Install it outside every allowed write path (a global prefix outside them, or `npx` run from outside the project). A copy in `<project>/node_modules/` with the project writable can be rewritten by a sandboxed command, and the next `srt` there runs the result unsandboxed. `checkDependencies()` returns a warning for a copy placed like that, also logged under `SRT_DEBUG`. A copy compiled into an application is unaffected.
- Linux Sandbox Strength: The Linux implementation provides strong filesystem and network isolation but includes an `enableWeakerNestedSandbox` mode that enables it to work inside of Docker environments without privileged namespaces. This option considerably weakens security and should only be used in cases where additional isolation is otherwise enforced.
- Weaker Network Isolation (macOS): The `enableWeakerNetworkIsolation` option re-enables access to `com.apple.trustd.agent`, which is needed for Go programs to verify TLS certificates via the macOS Security framework. This opens a potential data exfiltration vector through the trustd service and should only be enabled when Go TLS verification is required (e.g., when using `httpProxyPort` with a MITM proxy and custom CA).
- Apple Events (macOS): The `allowAppleEvents` option re-enables sending Apple Events and Launch Services open requests (`(allow appleevent-send)`, `(allow lsopen)`, and mach-lookups for `com.apple.coreservices.appleevents`, `com.apple.CoreServices.coreservicesd`, and `com.apple.coreservices.quarantine-resolver`), which `open`, `osascript`, and URL-opening helpers require. With these allowed, a sandboxed command can launch arbitrary applications with no user prompt, and launched applications run outside the sandbox entirely — so this option removes code-execution isolation, not just weakens it. Scripting already-running applications via Apple Events is additionally gated by macOS TCC automation consent, but launching via `open` is not. Only enable this when commands inside the sandbox genuinely need to open URLs or applications.

### Known Limitations and Future Work

**Linux proxy bypass**: Currently uses environment variables (`HTTP_PROXY`, `HTTPS_PROXY`, `ALL_PROXY`) to direct traffic through proxies. This works for most applications but may be ignored by programs that don't respect these variables, leading to them being unable to connect to the internet.

**Future improvements:**

- **Proxychains support**: Add support for `proxychains` with `LD_PRELOAD` on Linux to intercept network calls at a lower level, making bypass more difficult
